# Self-hosted sandbox demos

This file is the runbook for the four poller demos, `docker/`,
`docker-memory/`, `archil/`, and `openshell/`. The five webhook-started
providers (`cloudflare-containers/`, `cloudflare-worker/`, `daytona/`, `modal/`,
`vercel/`) share one agent and one environment, declared in `webhook-demo/`
and created with `ant apply --yes .` from that directory. Never run
`ant apply` from this directory: it walks into the poller demos and creates
their resources too, and the `claude-lock.json` it leaves here is then found
first by every directory below. Each provider's README is its own runbook:
setup, deploy, register the `session.status_run_started` webhook in the
Console, test. Their environment key and webhook secret go in the provider's
own secret store, never in a file here.

The Docker demos share one shape: a self-hosted environment is a work queue, the
host runs `ant beta:worker poll --on-work on-work.sh` with the environment
key, and `on-work.sh` starts one short-lived Docker container per claimed
session. In `docker/` the container runs `ant beta:worker run` with the
environment key. In `docker-memory/` the container runs the Python SDK's
`EnvironmentWorker` (`worker.py`) with only a per-session token, and the
session's memory store is mounted at `/mnt/memory/<slug>` and synced back.
`archil/` has the same host side (`on-work.py` instead of `on-work.sh`)
but runs each session in an Archil persistent sandbox with a shared EDGAR
disk instead of a local container: see its README for the extra Archil
credentials, `pip install -r requirements.txt`, and the one-time
`python seed.py` data load. `openshell/` has the same host side too, but its
`on-work.sh` runs `ant beta:worker run` in an NVIDIA OpenShell sandbox
confined by `policy.yaml` and pipes it the per-session token over stdin. The
sandbox belongs to the session: `on-work.sh` stops it when the worker exits
and restarts it for the session's next message. `README.md` here and in each
directory has the design. This file is the runbook.

## When the user asks to set one up, get it working, or debug it

For `openshell/`, read `openshell/setup-skill.md` first and walk the user
through it step by step. It has that demo's steps in order, the output to expect
from each, and where to find OpenShell's policy reference. For
`openshell-policy/`, get `openshell/` working, then follow the
`openshell-policy/` section at the end of this file. The debugging tables
below still apply.

1. **Invoke `/claude-api` first** for the Managed Agents reference (agents,
   environments, sessions, memory stores). Don't guess field names.
2. **Check the host**: `docker version` works for this user, `ant --version`
   is 2.0 or later, `jq` is on PATH,
   and `ant auth status` shows a login, or the user exports
   `ANTHROPIC_API_KEY` (the CLI does not read `.env` on its own). Nothing
   else: the Python SDK only runs inside the `docker-memory/` image.
   `openshell/` needs more: Docker 28 or later, `openshell --version` prints
   0.1.x (0.0.x has a different CLI), and `openshell sandbox list` succeeds.
   Don't use `openshell status` as the gateway check: it exits 0 with no
   gateway configured. The `ant` that runs inside a sandbox is the copy in
   the image, which the Dockerfile pins. If `openshell` is missing,
   its README has the pinned install command. Ask before you run it: it
   installs a system package and starts the gateway as a user service.
3. **`ant apply --yes .`** from the demo's directory creates the resources
   from `agents/*.md`, `environments/*.yaml`, and `memory_stores/*.yaml`,
   and records their IDs in `./claude-lock.json`. You have no terminal for
   its confirmation prompt, hence `--yes`. Run `ant apply --dry-run .` first
   if you want to show the user the plan. Re-running after a file edit
   updates the same resources in place as a new agent version. If it says
   `refusing to apply`, a resource was changed or archived in the Console:
   show the user the reason it printed before reaching for `--force`.
4. **The one step you can't do for the user**: the environment key. They
   mint it in the Console (Environments, the environment `ant apply` just
   created, Keys). Its `env_...` ID is in the apply output and in
   `claude-lock.json`. Then they `cp .env.example .env` and add
   `ANTHROPIC_ENVIRONMENT_KEY=...` to `.env` (the example line is commented
   out). Ask them to paste it there. Never echo it or log it.
5. **Start the sandbox side** with `./start.sh` and leave it running. It
   builds the image first. Healthy output ends with `polling env=env_...`.
   In `openshell/` it exits before the build if no gateway answers.
6. **Create a session from a second terminal** with the
   `ant beta:sessions create ... --initial-event ...` command from that
   demo's README (`docker-memory/` adds `--resource "{type: memory_store, ...}"`).
   The IDs come from `claude-lock.json` with the `jq` lines in that README,
   and `archil/` wraps the same thing in `./fanout.sh`. In `openshell/` keep
   the `session=$(...)` form: step 9 needs the ID.
7. **Watch it run** in the `start.sh` terminal: `[on-work] session=sesn_...
   (starting)`, then the container's own log (tool calls, and in the memory
   demo `downloaded N memories ... -> /mnt/memory/...`), then
   `session idle after end_turn ...; stopping` 60s after the agent finishes,
   and the container exits. One poller serves one session at a time (the CLI
   stops a work item when `on-work.sh` returns, so the script stays attached
   to the container). For concurrent sessions run more `start.sh` processes.
   In `openshell/` the first line is `[on-work] session=sesn_... work=sesn_...
   sandbox=shs-... (creating)`, or `(restarting)` for a later message to the
   same session, and the last is `[on-work] session=sesn_... worker exited
   rc=0, stopping shs-...`.
8. **Memory demo, prove persistence**: after the first container exits,
   create a second session asking what it remembers and confirm the recall
   in `ant beta:sessions:events list --session-id ...`. Server side:
   `ant beta:memory-stores:memories list --memory-store-id "$store" --view full`
   (`$store` as read from `claude-lock.json` in that README).
9. **OpenShell demo, check the policy held**: read the agent's report with
   the `ant beta:sessions:events list` command from its README. The writes to
   `/workspace` and `/tmp` succeed. `/etc/hi.txt` gets `Permission denied`,
   `example.com` gets `curl: (7) Failed to connect`, and `/v1/models` gets a
   403 with `"error":"policy_denied"`. Those three failures are the demo
   working, not bugs to fix. OpenShell's record of the two network denials:
   `openshell logs "$sandbox" --source sandbox -n 500 | grep -E 'ALLOWED|DENIED' | grep -v SSH:`
   (`$sandbox` as looked up in that README).

## Debugging

| Symptom | Cause and fix |
|---|---|
| Session sits in `running`, container log shows `tool 'repl' not owned by this runner` and nothing else happens | The agent isn't pinned to `tools: [{type: agent_toolset_20260401}]`. The file in `agents/` pins it. A hand-made agent may not. (A pinned agent can still log the odd `repl` line and carry on: that's fine.) |
| `on-work.sh` logs `carried no per-session secret` and exits 1 (memory demo, `openshell/`) | The environment issued no per-session token, so the sandbox would have no credential. Memory needs that token. Use `docker/` on that environment. |
| `sessions create --resource` returns 400 `resources are not supported with self-hosted environments` | The org doesn't have memory on self-hosted environments enabled yet. Nothing to fix locally. |
| Container log shows `failed to download skill` (memory demo) | Expected: the skills API takes the environment key, which this variant never puts in a container. See the README. |
| `start.sh` says `set ANTHROPIC_ENVIRONMENT_KEY` | Step 4 wasn't done: the key is neither in `.env` (uncommented) nor exported in that shell. |
| `start.sh` says `no environment ID` although `ant apply` ran and now reports `Everything is up to date` | `ant apply` was first run from another directory (the repo root, say), so `claude-lock.json` lives there and later runs walk up and adopt it. The scripts only read the lockfile beside them: move that `claude-lock.json` into the demo directory (its keys must read `./agents/...`, so if they carry a longer path, archive those resources with `ant apply --prune` from where it was created and apply again from the demo directory). |
| A user set up `docker/` or `docker-memory/` earlier with `agents/setup.sh` and has `CLAUDE_*_ID` lines in `.env` | `start.sh` still honors `CLAUDE_ENVIRONMENT_ID`, so their environment and key keep working. `ant apply` can't adopt those resources: either keep using them (read the agent and store IDs from `.env` for `sessions create`), or archive them in the Console and `ant apply .` fresh, then mint a key for the new environment. |
| Poller gets 401 | The environment key doesn't belong to the environment in `claude-lock.json`, or `ANTHROPIC_BASE_URL` in `.env` points at a different API host than the one `ant apply` used (the lockfile's `origin.base_url`). |
| `ant apply` prints `tracks resources on workspace X, but the credentials in use target Y` | `claude-lock.json` was written with different credentials (another `ant` profile or org). Re-run with that profile (`--profile`), or delete the lockfile to create fresh resources in the current workspace. |
| Container can't reach a service on the host (rootless Docker) | `SANDBOX_DOCKER_RUN_ARGS="--add-host=host.docker.internal:host-gateway" ./start.sh` and address the host as `host.docker.internal`. |
| Disk fills with `shs-ws-*` / `shs-mem-ws-*` volumes | Per-session `/workspace` volumes are never removed automatically. `docker volume rm` the dead sessions' ones. |

The rest are `openshell/` only. The gateway's log is
`journalctl --user -u openshell-gateway` on Linux. Its config file is
`~/.config/openshell/gateway.toml`, which opens with `[openshell]` and
`version = 2`. Restarting the gateway stops every running sandbox, so do it
when no session is live.

| Symptom | Cause and fix |
|---|---|
| `start.sh` says `no OpenShell gateway answered` | `openshell sandbox list` failed. Run `openshell status` to see why. `No gateway configured.` means the CLI has none registered: `openshell gateway add https://127.0.0.1:17670 --local --name openshell`. If one is registered and doesn't answer, restart it with `systemctl --user restart openshell-gateway` (`brew services restart openshell` on macOS) and read its log. |
| Gateway log shows `Using compute driver driver=kubernetes`, then `sandboxes.agents.x-k8s.io is forbidden` | The host is itself a Kubernetes pod (a cloud dev environment, a CI runner). With no driver set the gateway tries Kubernetes, then Podman, then Docker, and it takes `KUBERNETES_SERVICE_HOST` in its environment to mean Kubernetes. Pin the driver: `compute_driver = "docker"` under `[openshell.gateway]` in `gateway.toml`, or `OPENSHELL_COMPUTE_DRIVER=docker` in the gateway's environment. Restart the gateway. |
| `on-work.sh` exits 1 about 15s after `(creating)` with `ControlSupervisorStartFailed: Docker supervisor exited before becoming ready` and `failed to connect to OpenShell server` | Rootless Docker. Each sandbox's supervisor container uses host networking and dials the gateway on `127.0.0.1`, which under rootless Docker is RootlessKit's loopback, not the host's. `openshell doctor check` passes anyway. What worked on the one rootless host tested: `grpc_endpoint = "https://10.0.2.2:17670"` under `[openshell.drivers.docker]` in `gateway.toml`, and `10.0.2.2` added to the server certificate with `openshell-gateway generate-certs --output-dir ~/.local/state/openshell/tls --server-san host.openshell.internal --server-san 10.0.2.2`, which logs `server TLS certificate refreshed for current SAN set`. Restart the gateway. It stays bound to `127.0.0.1`. The fix may not carry over: `10.0.2.2` reaches the host only when slirp4netns runs without `--disable-host-loopback`, and Docker's stock `dockerd-rootless.sh` normally passes that flag. That case is untested. |
| `sandbox create` fails with `IdentityResolutionFailed: descriptor error: workload identity must not contain UID or GID zero` | The image declares `USER root`, and OpenShell refuses to run a workload as root. Keep the Dockerfile's `USER sandbox`, or use another non-root user that owns `/workspace` (OpenShell never chowns it). |
| `sandbox create` fails with `name exceeds maximum length (N > 19)` | A sandbox name is at most 19 characters of `[a-z0-9-]`. `on-work.sh` spends them on `shs-` plus the last 15 characters of the session ID, and keeps the whole ID in the `session` label. A longer prefix has to take fewer characters of the ID. |
| Every bash call returns `bash: start bash pty: open /dev/ptmx: permission denied` while read, write, and grep still work | `/dev/ptmx` and `/dev/pts` are gone from `read_write` in `policy.yaml`. The worker runs bash on a pseudo-terminal and needs both. Put them back, then test with a new session: file rules are fixed once a sandbox has started. |
| Worker log shows `failed to download skill`, or `openshell logs` shows `DENIED` on `/v1/skills/...` or `/v1/memory_stores/...` | Expected: `policy.yaml` allows only the six routes a session with no skills and no memory store uses, and the demo does not cover either one. The worker carries on without the skill. Bake skill files into the image, and use `docker-memory/` for memory. |
| Every call the worker makes gets a 403 with `"error":"policy_denied"`, starting with the heartbeat | The sandbox was created from `policy.yaml` as it is on disk, with `SESSION_ID` and `ENVIRONMENT_ID` still in the paths. `on-work.sh` fills the two IDs in with `sed` before `sandbox create`. Do the same for a sandbox you create by hand. |
| `on-work.sh` logs `is in Error and cannot be stopped: deleting it, /workspace included`, or `is in Error, deleting it` on the next work item | The sandbox's main process (`sleep infinity`) died, most likely killed by the agent, which runs as the same user, or `sandbox create` failed after the gateway accepted it (an image it cannot pull). OpenShell can neither start nor stop a sandbox in `Error`, so the script deletes it. After a killed main process, the session's next message gets a new sandbox with an empty `/workspace`. After a failed create, the session is stuck (next row): fix the image and create a new session. |
| `ant beta:sessions:events send` returns 400 `waiting on responses to events [...]` for a `user.message` | `on-work.sh` exited non-zero on that session's work item, so nothing answered the agent's tool call and nothing retries it. Fix what `on-work.sh` logged, then create a new session. |
| `openshell policy update ... --wait` prints `Timeout waiting for policy version N to load` and exits 124 | The sandbox is stopped, which it is from about 60s after the agent's last turn. The change is saved anyway and loads at the next start. Leave `--wait` off unless a worker is up. |
| `curl` run through `openshell sandbox exec` gets `curl: (7) Failed to connect` even on one of the six routes | The network rule names `/usr/local/bin/ant`, so it covers `ant` and the processes `ant` starts. The agent's shell is a child of the worker. A command you `exec` is not. Test the network policy through a session. |
| `openshell sandbox exec` hangs in a script and `--timeout` never fires | When stdin is not a terminal, `sandbox exec` reads it to the end before it sends the request, so an inherited pipe that stays open blocks it forever. Add `</dev/null`, as `on-work.sh` does on its `pgrep` call. The other `openshell` subcommands do not read stdin. |
| Worker log shows `stream disconnected; reconnecting` about 10s after a sandbox starts, or right after `openshell policy update`, and `openshell logs` shows `DENIED api.anthropic.com:443 [reason:L7 tunnel closed before inspection because policy changed ...]` | Expected. OpenShell closes a sandbox's open connections whenever it loads a policy, and it does that once about 10s after every start. The worker reconnects its event stream and picks up any tool call it missed. |
| Stopped `shs-*` sandboxes pile up in `openshell sandbox list` | By design: stopping keeps `/workspace` for the session's next message, and nothing removes a sandbox afterward. `openshell sandbox delete $(openshell sandbox list --selector app=shs-openshell --names)` deletes them all, running ones included, along with their decision logs. Run it when no session is live. |

All four `start.sh` scripts deliberately `unset ANTHROPIC_API_KEY ANTHROPIC_AUTH_TOKEN`:
the sandbox host runs on the environment key alone. Don't "fix" that.
`openshell-policy/start.sh` does the same.

## openshell-policy/

`openshell-policy/` extends `openshell/`: its `start.sh` runs
`openshell/on-work.sh` with `ON_WORK_HOOK=openshell-policy/dispatcher/hook.sh`,
which decides each session's policy. Get `openshell/` working first; the
OpenShell, Docker and gateway checks above all apply. Then, from
`openshell-policy/`:

1. **`make dev && make test`**: a venv with `agentpolicy`, the generated gRPC
   client, and the unit tests. They need no API access and no OpenShell, and
   they run `../openshell/on-work.sh` for real against a stub `openshell`.
   With `openshell-prover` on PATH, `tests/test_real_prover.py` runs too.
2. **`make keys && make check`**: signs the demo ceiling under `state/demo/`
   with a local key, then proves the `hello` profile inside it. `check`
   needs `openshell-prover` on PATH (it comes with OpenShell).
3. **`make apply ANT_FLAGS=--yes`** (not `ant apply .`, and `--yes` because
   you have no terminal for its prompt): it names `agents` and `environments`,
   because a plain `ant apply .` would take the skill files under `sandbox/`
   for skill resources. It then maps the worker environment to the `hello`
   profile. The user mints the environment key in the Console and puts it in
   `openshell-policy/.env`. Never echo it. If the user made their own
   self-hosted environment instead, add `ANTHROPIC_ENVIRONMENT_ID=env_...` to
   `.env` and map it: `.venv/bin/agentpolicy environment set env_... hello`.
4. **`make openshell-settings && make image`**: gateway settings (proposals
   on, auto-approval off), then `openshell/`'s image and this one on top.
5. **Three long-running terminals**: `make dispatcher`, `make reviewer`,
   `make audit`. Healthy dispatcher output ends with `polling env=env_...`;
   the reviewer and the audit collector print one line and wait.
6. **`make enforce-check`** (optional, no API access): one throwaway sandbox,
   four requests, and the gateway's own log checked for the four decisions a
   proof predicts.
7. **`make demo`**: example.com approved then promoted, api.github.com
   rejected as `outside_ceiling` (twice at most: the breaker stops a session
   at three), a second session that needs no proposal, and a shrink dry run.
   The rejection is the demo working. `make status` and `state/ledger.jsonl`
   show every decision.

On a Mac where endpoint security blocks OpenShell's binaries, the README's
"Running the gateway in Docker" runs the gateway in a container and everything else
through `scripts/ops`. Commands that need the user's API credentials (`make
demo`, `make reviewer`, `agentpolicy stop`/`resume`) take `OPS_ANT_PROFILE=1`;
`make dispatcher` never does.

| Symptom | Cause and fix |
|---|---|
| The dispatcher logs `[hook] ... no profile for environment env_...; refusing` | The environment is not in the operator's map. `agentpolicy environment set env_... <profile>`. Metadata on the session or agent never chooses a profile, by design. |
| The dispatcher logs `[hook] ... stopped (...); refusing` | A stop covers the session (`agentpolicy status` lists them). `agentpolicy resume` with the same scope lifts it, frees the work item the refusal left `stopping`, and interrupts the session so its next message runs. |
| `agentpolicy check` or the dispatcher says a ceiling is `not signed` or changed since it was signed | `policy/` changed after `make keys`. Run `make keys` again; it re-signs the demo copy. In production, the policy owner re-signs. |
| `make check` or `make sign` fails with `policy/ or agentpolicy.yaml changed since 'make keys' copied it` | The make targets read the demo's copy under `state/demo/`, which is now stale. `make keys` copies and signs again. |
| Any command exits 2 with `no config at ...` | agentpolicy refuses to run on defaults, which would read and write a ledger no dispatcher uses. Run it from `openshell-policy/`, or set `AGENTPOLICY_CONFIG` (the make targets set it to `state/demo/agentpolicy.yaml`). |
| The dispatcher logs `[hook] ... this session's agent reaches the network outside its sandbox: ...` | The agent has web tools, MCP servers or sub-agents, which the ceiling does not govern. Turn them off on the agent, or set `profiles.<name>.outside_routes: true` if the user accepts that. |
| The dispatcher logs `[hook] ... profile ... does not list agent agent_...` | `profiles.<name>.agents` is set and this agent is not in it. Add the id, or send the agent's sessions to another environment. |
| `[on-work] ... the new sandbox's policy is not the one asked for; refusing` | The gateway added to the policy at create time (a gateway-wide policy, or a provider's rules) and the result does not prove inside the ceiling. `openshell sandbox get <name> --policy-only` shows what it holds. |
| Decisions in the ledger with code `gateway_draft` | OpenShell drafts a rule for every denied connection. They are rejected unread and do not count toward the breaker. Expected. |
| A proposal is escalated with code `revoked`, or `promote` skips a grant that `is in revoked.txt` | The profile's `revoked.txt` lists that host and port: a person or `shrink` took it away. Deleting the line gives it back; that is the user's call. |
| `make enforce-check` reports a missing decision | The gateway is not enforcing what the prover proved, or egress from this host intercepts TLS so no request-level decision is logged. Try `CHECK_URL=http://...` for a plain-HTTP host; if it still fails, do not trust proofs on this OpenShell version. |
| Every proposal is rejected with `proposals_disabled` | `profiles.<name>.proposals` is off in `agentpolicy.yaml`, the default for a profile not listed. Only the demo's `hello` has it on. |
| `make demo` stops at `no audit log for sesn_...` | `make audit` is not running, or not against this gateway. |
| `[on-work] ... cannot be used as it is`, then `replacing ..., /workspace included` | A reused or stopped sandbox no longer proves inside the ceiling, or a stop locked it down. Expected; the new sandbox starts from a freshly proved policy and an empty `/workspace`. |
| The dispatcher refuses a session after a prover result other than `exceeds_boundary`, and the sandbox is still there | `verify-sandbox` got no verdict, so it kept the sandbox and ran nothing. `error` or `inconclusive`: `openshell-prover` is missing from PATH or timed out. `unsupported`: the sandbox holds a rule that cannot be proved, most often one approved by hand; remove it with `openshell policy update`, or delete the sandbox and lose its `/workspace`. Then `agentpolicy resume --session sesn_...` frees the work item the refusal left `stopping` and interrupts the session, and its next message runs. |
| A proposal is left pending with `unenforced_rule`, or with `unproven` and `without enforced inspection` | The rule names a `protocol` without `enforcement: enforce`, or sets `tls: skip` or `allowed_ips`. Reject it with a reason (`openshell rule reject`), so the agent proposes it again with `enforcement: enforce`. Approved as it is, the sandbox no longer proves inside the ceiling and gets no worker at the session's next work item. |
| `agentpolicy stop` prints `THE STOP IS NOT RECORDED` | The ledger could not be written (a full disk, permissions). The sandboxes were still halted, but the dispatcher would serve those sessions again. Fix the disk and run the same stop again. |
| `agentpolicy stop` prints `recorded in ...` and exits 1 | The dispatcher already refuses the covered sessions. `a sandbox this stop covers may still be running`: the gateway did not answer; run the same stop again once `openshell sandbox list` works. `could not be sent user.interrupt`: the sandboxes are halted, and the API refused the interrupt (an archived session, say); the `halt` entries in the ledger say why. |
| `resume` says it is `not checking the Managed Agents API for stuck work items` | The process has no API credentials. Run it with `ant auth login` done (under `scripts/ops`, with `OPS_ANT_PROFILE=1`). |
