# Self-hosted sandboxes

Four demos of running managed-agent sessions on infrastructure you
control. All have the same shape: a self-hosted environment
(`config: {type: self_hosted}` in `environments/self-hosted.yaml`) is a work
queue rather than a sandbox template, a host process polls it with the
environment key, and each claimed session runs in its own short-lived
sandbox. The first two use plain Docker containers on the host, the third
uses Archil persistent sandboxes with a shared disk, and the fourth uses
NVIDIA OpenShell sandboxes governed by a policy file.

- [`docker/`](docker/) is the baseline, all `ant` CLI. The host runs
  `ant beta:worker poll` and each container runs `ant beta:worker run`.
  One credential, the environment key, everywhere, including inside the
  containers. An agent can read its container's environment, so in this
  variant the containers protect the host, not sessions from each other.
- [`docker-memory/`](docker-memory/) adds a memory store. The host side is
  the same CLI poller, and the container runs the Python SDK's
  `EnvironmentWorker`, which downloads the session's memory store to
  `/mnt/memory/...`, syncs edits back, and exits. The environment key never
  enters a container: each one authenticates with a per-session token
  instead, so a session cannot reach another session's work or memories.
- [`archil/`](archil/) runs each session in an [Archil](https://archil.com)
  persistent sandbox (a microVM created through the Archil Python SDK) with
  a 70 GB SEC EDGAR data set mounted as a shared disk. The host side is the
  same CLI poller with a Python `on-work.py`. Every sandbox reads the same
  disk and checks out its own `reports/<session>/` directory for writing,
  so many analyst sessions run in parallel against one copy of the data.
- [`openshell/`](openshell/) runs each session in its own
  [NVIDIA OpenShell](https://docs.nvidia.com/openshell/latest/about/overview)
  sandbox, governed by `policy.yaml`: a filesystem allowlist and one network
  rule (six routes on `api.anthropic.com`). The host side is the same CLI
  poller, and the sandbox side is the CLI too, with no SDK worker.
  `ant beta:worker run` reads the per-session token from stdin through
  `--work-secret-file`, so the environment key never enters a sandbox.
  - [`openshell-policy/`](openshell-policy/) builds on it through its
    policy hook: each kind of agent gets a ceiling a person signs, starts
    with the least access, and grows, promotes and shrinks its network
    rules, with OpenShell's prover deciding every change. It adds a kill
    switch, a ledger of every policy decision, and a record of the connections
    OpenShell allowed and denied.

Five more variants are started by a webhook instead of a poller, each on a
different provider's compute. Anthropic sends `session.status_run_started`, a
handler you deploy verifies it, drains the environment's work queue, and
starts one sandbox per claimed session. They share one agent and one
self-hosted environment, which `ant apply .` creates from
[`webhook-demo/`](webhook-demo/). Those files sit in their own directory, not
in this one, for two reasons. `ant apply` walks the directory it is given, so
running it here would also create the four poller demos' resources. And it
writes `claude-lock.json` beside the first directory it is run from, then finds
that file again from any directory below it, so a lockfile here would capture
the poller demos' IDs where their `start.sh` does not look.
It is a different environment from the poller demos', because an environment
is one queue and a poller and a webhook handler on the same queue would
compete for its sessions. Each README is its own runbook: deploy, register
the webhook, test.

- [`cloudflare-containers/`](cloudflare-containers/): a Worker starts a
  [Cloudflare Container](https://developers.cloudflare.com/containers/) per
  session running `ant beta:worker run`. Like `docker/`, the environment key
  goes into the container, so use it only when sessions trust each other.
- [`cloudflare-worker/`](cloudflare-worker/): no container. A Durable Object
  runs the TypeScript `SessionToolRunner` over an in-memory filesystem with a
  stub `bash`. The reference for passing your own tools to the runner.
- [`daytona/`](daytona/): a FastAPI app starts a [Daytona](https://www.daytona.io/)
  sandbox per session running the Python SDK worker.
- [`modal/`](modal/): a [Modal](https://modal.com) app starts a Modal Sandbox
  per session with a per-session Volume at `/workspace`, running the same
  Python SDK worker.
- [`vercel/`](vercel/): a Vercel Function starts a
  [Vercel Sandbox](https://vercel.com/docs/vercel-sandbox) per session running
  the TypeScript SDK worker.

Memory stores mount at a fixed path on the sandbox filesystem, so two
sessions on one unvirtualized machine would read and overwrite each
other's memories. One container per session is the recommended way to run
more than one session per host once memory is attached. The
`docker-memory/` README covers the mechanics.

In all four, the resources are files: the agent under `agents/`, the
environment under `environments/`, and in `docker-memory/` the memory store
under `memory_stores/`.
[`ant apply .`](https://platform.claude.com/docs/en/cli-sdks-libraries/cli/apply)
creates them and records their IDs in `claude-lock.json`, which the scripts
read, and after you edit a file, running it again updates the same
resources. The one manual step is the environment key, which you mint in the
Console for the environment `ant apply` created.
