# EDGAR analysts on Archil

Run managed-agent sessions in [Archil](https://archil.com) persistent
sandboxes, with the whole SEC EDGAR insider-filing history mounted as a
directory. Ask for a profile of a company or a person and an analyst agent
maps the insiders, their roles and trades over time, and the other
companies those people file at, working on the data in place. Fan out one
analyst per subject: they all read the same disk and each writes its report
back to it.

The control plane is a normal self-hosted environment. A host process runs
`ant beta:worker poll`, and for each claimed session `on-work.py` creates an
Archil sandbox, mounts the disk at `/mnt/edgar` in shared mode, checks out a
per-session report directory, and runs `ant beta:worker run` there until the
session idles.

## How to use it

Needs Python 3.10+ with the Archil SDK (`pip install -r requirements.txt`),
`jq`, and the [`ant` CLI](https://platform.claude.com/docs/en/cli-sdks-libraries/cli/quickstart)
2.0 or later (`brew install anthropics/tap/ant`) with `ant auth login`. On
the Archil side, in the [console](https://console.archil.com): a disk (use
its `dsk-...` ID), an **API key** from the API keys page, and a **Disk
Token** from the disk's page.

```sh
cd managed-agents/self-hosted-sandboxes/archil
claude "help me set up and run this Archil EDGAR demo"
```

Or by hand, from this directory:

```sh
pip install -r requirements.txt
ant apply .            # creates the self-hosted environment + agent, records their IDs in claude-lock.json
cp .env.example .env
# Fill in .env: ANTHROPIC_ENVIRONMENT_KEY (Console -> Environments -> Keys),
# ARCHIL_API_KEY, ARCHIL_REGION, ARCHIL_DISK, ARCHIL_MOUNT_TOKEN, SEC_USER_AGENT
set -a; . ./.env; set +a
python seed.py         # loads the EDGAR data sets onto the disk (see below)
./start.sh             # polls the environment with 3 workers
```

[`ant apply`](https://platform.claude.com/docs/en/cli-sdks-libraries/cli/apply)
reads the agent from `agents/edgar-analyst.md`, whose frontmatter is the
configuration and whose prose is the system prompt that describes the
tables, and the environment from `environments/self-hosted.yaml`. It shows
the plan and creates both once you approve. To retune the analyst, edit its
file and run `ant apply` again: it publishes a new version of the same
agent, because `claude-lock.json` remembers which resources these files
became. This repository ignores that file, since every reader creates their
own resources. In a project of your own, commit it.

From another terminal, start one analyst per subject, a company or a
person:

```sh
./fanout.sh "Tesla" "Venture Global (NYSE: VG)" "Sanjit Biswas, CEO of Samsara"
```

Insider filings only cover SEC registrants. A private company can still
appear in the Form D data with its officers and directors, and the agent
says what the data cannot show.

`start.sh` streams every sandbox's log. When an analyst finishes, its
five-line summary is the last message in the session (`fanout.sh` prints
the command) and the full report is on the disk at
`reports/<session>/report.md`, readable from any machine that mounts the
disk.

## The data

`seed.py` starts with the SEC's
[insider transactions data sets](https://www.sec.gov/data-research/sec-markets-data/insider-transactions-data-sets):
every Form 3, 4, and 5 since 2006 as quarterly tab-separated tables, about
10 MB zipped and 100 MB unpacked per quarter, 80-odd quarters in all. Each
quarter's `REPORTINGOWNER.tsv` (who filed: CIK, name, relationship, title)
joins `SUBMISSION.tsv` (which company) and `NONDERIV_TRANS.tsv` (what they
traded) on `ACCESSION_NUMBER`, which is what lets an agent walk from a
person to their companies to the other people at those companies.
Re-runs only fetch missing quarters.

Two more quarterly series load the same way: the
[Financial Statement Data Sets](https://www.sec.gov/data-research/sec-markets-data/financial-statement-data-sets)
(every number in every 10-K and 10-Q since 2009, about 640 MB a quarter)
and the [Form D data sets](https://www.sec.gov/data-research/sec-markets-data/form-d-data-sets)
(private offerings since 2008, with the officers and directors of the
private companies raising money).

`seed.py` also loads EDGAR's two bulk indexes: `submissions.zip` (every
company's complete filing history, about a million JSON files, 5 GB) and
`companyfacts.zip` (every XBRL financial fact, 20k files, 18 GB). With
those, an agent can walk from an insider to the company's proxy statements
and 8-Ks, fetch the ones it needs from sec.gov, and put the trades against
the financials. The full load is about 70 GB on the disk and takes an hour
or two. `EDGAR_FROM=2021q1` cuts the quarterly series to five years.

The SEC requires a `User-Agent` naming you on every download: set
`SEC_USER_AGENT` in `.env`.

## How it works

| | |
|---|---|
| `agents/edgar-analyst.md`, `environments/self-hosted.yaml` | The agent and the self-hosted environment, as files for `ant apply`. The system prompt describes the tables, and the agent pins `tools: [{type: agent_toolset_20260401}]`, the toolset `ant beta:worker run` serves. |
| `sandboxes.py` | Three helpers over the [Archil Python SDK](https://pypi.org/project/archil/): create a sandbox, run a command to completion over the sandbox's process API (a websocket that streams stdout and stderr back while the command runs, reattaching if the connection drops), stop and delete. Also the bootstrap script that installs `ant` and `archil` in a fresh sandbox. |
| `seed.py` | One sandbox, exclusive mount, downloads and unpacks the three quarterly series and the two bulk indexes. |
| `on-work.py` | Once per claimed session: sandbox, `archil mount --shared`, `archil checkout reports/<session>`, `ant beta:worker run`, `checkin`, unmount, delete. |
| `start.sh` | Launches `WORKERS` pollers (default 3). One poller serves one session at a time, because the CLI stops a work item when `on-work.py` returns. |
| `fanout.sh` | One session per argument, on the agent and environment recorded in `claude-lock.json`. |

Sandboxes start from the stock `python:3.13` image and install the two
CLIs at boot (about 30s). Archil publishes its client through an install
script pinned by `ARCHIL_CLIENT_VERSION`. Vendor the binary for production.

Shared mode is how many sandboxes read one disk at once: the mount is
read-only until a path is checked out, and `archil checkout` gives one
client exclusive write access to that path. Each session checks out only
its own `reports/<session>/`, so analysts never block each other and cannot
overwrite the data or each other's reports. Archil's
[sharing disks](https://docs.archil.com/concepts/sharing-disks) page covers
the model.

Credentials: the environment key claims work and goes into each sandbox for
`ant beta:worker run`, the Archil mount token goes into each sandbox for
`archil mount`, and the Archil API key stays on the host. An agent runs bash in
its sandbox and can read the two tokens there, so the sandboxes protect the
host, not sessions from each other. Scope the token to a disk that holds
nothing else.

If `on-work.py` exits non-zero (bad disk ID, expired token), the poller
stops that work item and the session is not re-queued. Fix `.env` and
create a new session.
