# Cloudflare Containers: one container per session, started by a webhook

Run managed-agent sessions in [Cloudflare Containers](https://developers.cloudflare.com/containers/).
A Worker (`src/index.ts`) receives Anthropic's `session.status_run_started`
webhook, verifies it with `client.beta.webhooks.unwrap()`, and drains the
self-hosted environment's work queue. For each claimed session it starts a
per-session container (`src/container.ts`, a Durable Object keyed by session
ID) whose entrypoint is `ant beta:worker run`. The CLI serves the session's
tools (`bash`, `read`, `write`, `edit`, `glob`, `grep`), heartbeats the
work-item lease, and exits 60s after the session idles.

The webhook is only a wake-up signal. Each delivery drains everything that is
queued, so one delivery recovers any that were missed.

## One key, shared trust

`ant beta:worker run` has no per-session credential, so the Worker passes the
**environment key** into every container. The agent runs arbitrary bash, so it
can read that key, and the key can claim any session's work in the
environment. Here the containers protect Cloudflare's hosts, not sessions from
each other. Use this variant only when every session in the environment trusts
every other. It fails closed: the Worker force-stops and refuses every work item
until you set `ALLOW_ENVIRONMENT_KEY_IN_SANDBOX = "true"` in `wrangler.toml`, the
same switch the sibling providers use for their fallback. Once it is on, the
Worker logs a warning each time it starts a container.

[`../cloudflare-worker/`](../cloudflare-worker/) keeps the key out of anything
the agent can read, and [`../modal/`](../modal/), [`../daytona/`](../daytona/),
[`../vercel/`](../vercel/), and [`../docker-memory/`](../docker-memory/) give
each sandbox a per-session token instead.

## How to use it

Needs Node 20+, a Cloudflare account with Containers enabled, the
[`ant` CLI](https://platform.claude.com/docs/en/cli-sdks-libraries/cli/quickstart)
2.0 or later, `jq`, and
`ant auth login` once (or `ANTHROPIC_API_KEY` exported in your shell).

One-time setup, from `managed-agents/self-hosted-sandboxes/webhook-demo/`:

```sh
ant apply .          # creates the self-hosted environment + demo agent, records their IDs in claude-lock.json
jq -r '.resources["./environments/webhook-demo.yaml"].id' claude-lock.json    # the env_... ID the next step needs
# Mint a key for that environment in the Console (Environments -> it -> Keys)
```

[`ant apply`](https://platform.claude.com/docs/en/cli-sdks-libraries/cli/apply)
reads the agent from `agents/webhook-demo.md` and the environment from
`environments/webhook-demo.yaml`, shows the plan, and creates both once you
approve. The five webhook-started providers share that one directory, so run
it once whichever of them you deploy.

Deploy:

```sh
cd cloudflare-containers
npm install
# put the env_... ID from the setup step into wrangler.toml as ANTHROPIC_ENVIRONMENT_ID
npx wrangler secret put ANTHROPIC_ENVIRONMENT_KEY
npx wrangler secret put ANTHROPIC_WEBHOOK_SECRET    # any placeholder for now
npx wrangler deploy                                 # prints https://self-hosted-sandbox-containers.<you>.workers.dev
```

Register that URL in the Console (Manage -> Webhooks) for the event
`session.status_run_started`, in the same workspace as the environment. Copy
the `whsec_...` secret it issues and set it for real:

```sh
npx wrangler secret put ANTHROPIC_WEBHOOK_SECRET
```

Test, from this directory. The IDs come out of the lockfile by the file that
declares each resource:

```sh
lock=../webhook-demo/claude-lock.json
agent=$(jq -r '.resources["./agents/webhook-demo.md"].id' "$lock")
environment=$(jq -r '.resources["./environments/webhook-demo.yaml"].id' "$lock")
ant beta:sessions create --agent "$agent" --environment-id "$environment" \
  --initial-event '{type: user.message, content: [{type: text, text: "Which tools do you have? Try each one."}]}'
npx wrangler tail    # [webhook] polled work=... then the container's own JSON log
```

## How it works

| | |
|---|---|
| `src/index.ts` | The Worker. POST only, 1 MiB body cap, signature check, then poll → ack until the queue is empty (25 items at most). Skips any work item whose environment or ID shape is wrong. |
| `src/container.ts` | `SandboxContainer`, the Durable Object that owns one container. It streams the session's status to renew Cloudflare's `sleepAfter`, so Cloudflare does not reclaim the VM under a live `ant beta:worker run`. |
| `container/Dockerfile` | `debian:12-slim` + `ant` (pinned by `ARG ANT_VERSION`) + `rg`/`git`/`curl`/`jq`, running as a non-root `sandbox` user. `ENTRYPOINT ant beta:worker run`. |
| `wrangler.toml` | Bindings, the container image, `max_instances`, and the two non-secret vars. `ssh = { enabled = true }` lets you `wrangler containers ssh` into a runner while debugging. Turn it off for anything real. |

The CLI owns the idle policy: `--max-idle 60s` after `session.status_idle` with
`stop_reason: end_turn`, and any other event resets the clock. The Durable
Object owns the Cloudflare container's lifetime.

Deliveries are deduplicated on the event ID in the isolate's memory, with
"handled" and "in flight" tracked separately. That is best effort: Cloudflare
may serve a retry from another isolate. Nothing depends on it, because claiming
a work item is atomic on the server and a session's container is get-or-create.

Anyone who can create a session in your workspace with this `environment_id`
gets a container on your Cloudflare bill. The environment is the unit of trust.
