# Cloudflare Worker: the tool runner in a Durable Object, no container

Same webhook → drain the queue → per-session runner shape as
[`../cloudflare-containers/`](../cloudflare-containers/), but there is no
container. The runner is a Durable Object (`src/runner.ts`) running the
TypeScript SDK's `client.beta.sessions.events.toolRunner()` against an
in-isolate fake filesystem (`src/tools.ts`). `read`, `write`, `edit`, `glob`,
and `grep` work on a `Map<string, string>` held in the Durable Object. `bash`
returns a "not available" stub.

This is the library-usage reference for the lower-level `SessionToolRunner`:
you pass your own tools, and your code owns the work item's heartbeat and
force-stop. `EnvironmentWorker` composes all of that for you, but it pulls in
the Node-only `agent-toolset/node` module, which a Workers isolate cannot run.
For a real shell, use the Containers, Vercel, Modal, or Daytona variant.

## Where the key lives

The environment key stays in the Worker and the Durable Object, which is code
you wrote. The agent cannot read it: its bash is a stub and its filesystem is a
`Map`. No org API key is involved anywhere.

## How to use it

Needs Node 20+, a Cloudflare account, the
[`ant` CLI](https://platform.claude.com/docs/en/cli-sdks-libraries/cli/quickstart)
2.0 or later, `jq`, and
`ant auth login` once (or `ANTHROPIC_API_KEY` exported in your shell).

One-time setup, from `managed-agents/self-hosted-sandboxes/webhook-demo/`:

```sh
ant apply .          # creates the self-hosted environment + demo agent, records their IDs in claude-lock.json
jq -r '.resources["./environments/webhook-demo.yaml"].id' claude-lock.json    # the env_... ID the next step needs
# Mint a key for that environment in the Console (Environments -> it -> Keys)
```

[`ant apply`](https://platform.claude.com/docs/en/cli-sdks-libraries/cli/apply)
reads the agent from `agents/webhook-demo.md` and the environment from
`environments/webhook-demo.yaml`, shows the plan, and creates both once you
approve. The five webhook-started providers share that one directory, so run
it once whichever of them you deploy.

Deploy:

```sh
cd cloudflare-worker
npm install
# put the env_... ID from the setup step into wrangler.toml as ANTHROPIC_ENVIRONMENT_ID
npx wrangler secret put ANTHROPIC_ENVIRONMENT_KEY
npx wrangler secret put ANTHROPIC_WEBHOOK_SECRET    # any placeholder for now
npx wrangler deploy                                 # prints https://self-hosted-sandbox-worker.<you>.workers.dev
```

Register that URL in the Console (Manage -> Webhooks) for the event
`session.status_run_started`, in the same workspace as the environment. Copy
the `whsec_...` secret it issues and set it for real:

```sh
npx wrangler secret put ANTHROPIC_WEBHOOK_SECRET
```

Test, from this directory. The IDs come out of the lockfile by the file that
declares each resource:

```sh
lock=../webhook-demo/claude-lock.json
agent=$(jq -r '.resources["./agents/webhook-demo.md"].id' "$lock")
environment=$(jq -r '.resources["./environments/webhook-demo.yaml"].id' "$lock")
ant beta:sessions create --agent "$agent" --environment-id "$environment" \
  --initial-event '{type: user.message, content: [{type: text, text: "Write hello.txt, read it back, then grep it."}]}'
npx wrangler tail    # [webhook] polled work=... then [runner] dispatched tool=write ...
```

## How it works

| | |
|---|---|
| `src/index.ts` | The Worker. POST only, 1 MiB body cap, signature check, then poll → ack until the queue is empty (25 items at most). Skips any work item whose environment or ID shape is wrong. |
| `src/runner.ts` | `SandboxRunner`, one Durable Object per session. Runs `toolRunner()` detached with `ctx.waitUntil`, heartbeats the lease in parallel, and force-stops the work item on exit. |
| `src/tools.ts` | Six `betaZodTool` definitions over the fake filesystem: the same shape `client.beta.messages.toolRunner` accepts. `glob` and `grep` compile a `RegExp` from text the model wrote, so pattern length and match count are capped. |

Idle policy is the SDK default: the runner exits 60s after
`session.status_idle` with `stop_reason: end_turn`, and any other event resets
the clock.

Deliveries are deduplicated on the event ID in the isolate's memory, with
"handled" and "in flight" tracked separately. That is best effort: Cloudflare
may serve a retry from another isolate. Nothing depends on it, because claiming
a work item is atomic on the server and a session's runner is get-or-create.

The filesystem lives in the Durable Object's memory. It is gone when the
object is evicted, so treat this variant as a reference for the runner API, not
as somewhere to keep work.
