# Daytona: one sandbox per session, started by a webhook

Run managed-agent sessions in [Daytona](https://www.daytona.io/) sandboxes.
`daytona_webhook.py` is a FastAPI app. It receives Anthropic's
`session.status_run_started` webhook, verifies it with
`client.beta.webhooks.unwrap()`, drains the self-hosted environment's work
queue with `client.beta.environments.work.poller(drain=True, auto_stop=False)`,
and for each claimed session creates a Daytona sandbox, uploads
`sandbox_runner.py`, and starts it. Daytona sandboxes are full Linux
containers, so the default toolset (`bash`, `read`, `write`, `edit`, `glob`,
`grep`) works as it is.

`sandbox_runner.py` is an identical copy of the one in [`../modal/`](../modal/),
whose README explains what it does and how to customize its tools.

The webhook is only a wake-up signal. Each delivery drains everything that is
queued, so one delivery recovers any that were missed.

## Where the key lives

The environment key stays on the host that runs `daytona_webhook.py`. The
agent in the sandbox runs arbitrary bash, so whatever the sandbox holds, the
agent can read. It therefore gets the work item's per-session `secret` and
nothing else: the sessions token inside it is scoped to that one session, so a
leaked one cannot claim another session's work.

Two consequences:

- **Skills are not downloaded.** The skills API only accepts the environment
  key. The runner logs `failed to download skill` and carries on.
- **A work item with no secret is refused.** Some environments do not issue
  per-session secrets. The webhook force-stops such an item and logs
  `REFUSED`. To run it anyway with the environment key inside the sandbox,
  export `ALLOW_ENVIRONMENT_KEY_IN_SANDBOX=true` on the host. Do that only when
  every session in the environment trusts every other. It also restores skill
  downloads.

## How to use it

Needs Python 3.11+, a Daytona API key, the
[`ant` CLI](https://platform.claude.com/docs/en/cli-sdks-libraries/cli/quickstart)
2.0 or later, `jq`, and
`ant auth login` once (or `ANTHROPIC_API_KEY` exported in your shell).

One-time setup, from `managed-agents/self-hosted-sandboxes/webhook-demo/`:

```sh
ant apply .          # creates the self-hosted environment + demo agent, records their IDs in claude-lock.json
jq -r '.resources["./environments/webhook-demo.yaml"].id' claude-lock.json    # the env_... ID the next step needs
# Mint a key for that environment in the Console (Environments -> it -> Keys)
```

[`ant apply`](https://platform.claude.com/docs/en/cli-sdks-libraries/cli/apply)
reads the agent from `agents/webhook-demo.md` and the environment from
`environments/webhook-demo.yaml`, shows the plan, and creates both once you
approve. The five webhook-started providers share that one directory, so run
it once whichever of them you deploy.

Run the orchestrator:

```sh
cd daytona
# standardwebhooks backs client.beta.webhooks.unwrap(). Only this host needs it.
pip install fastapi uvicorn daytona-sdk standardwebhooks 'anthropic>=2.0.0,<3'

export DAYTONA_API_KEY=... DAYTONA_API_URL=...
export ANTHROPIC_ENVIRONMENT_ID=env_... ANTHROPIC_ENVIRONMENT_KEY=sk-ant-oat...
export ANTHROPIC_WEBHOOK_SECRET=placeholder    # until you register the webhook

uvicorn daytona_webhook:app --host 0.0.0.0 --port 8080
```

Put it anywhere that can serve HTTPS and reach the Daytona API: Fly, Render, a
VM behind a tunnel. Register its URL in the Console (Manage -> Webhooks) for
the event `session.status_run_started`, in the same workspace as the
environment. Export the `whsec_...` secret it issues as
`ANTHROPIC_WEBHOOK_SECRET` and restart.

Test, from this directory. The IDs come out of the lockfile by the file that
declares each resource:

```sh
lock=../webhook-demo/claude-lock.json
agent=$(jq -r '.resources["./agents/webhook-demo.md"].id' "$lock")
environment=$(jq -r '.resources["./environments/webhook-demo.yaml"].id' "$lock")
ant beta:sessions create --agent "$agent" --environment-id "$environment" \
  --initial-event '{type: user.message, content: [{type: text, text: "Which tools do you have? Try each one."}]}'
# uvicorn's output: [webhook] work=... session=... sandbox=... (created)
```

The runner's own log is `/tmp/runner.log` inside the Daytona sandbox.

## How it works

| | |
|---|---|
| `daytona_webhook.py` | One route, `POST /`. 1 MiB body cap, signature check, then the SDK poller drains the queue. Skips any work item whose environment or ID shape is wrong. A started sandbox labelled with the session ID is reused. |
| `sandbox_runner.py` | Decodes the sessions token from `ANTHROPIC_WORK_SECRET`, builds the client with it, and calls `handle_item()`. |

`_spawn()` runs `pip install` inside each fresh sandbox, which adds 10 to 15
seconds before the runner starts. For production, bake the SDK into a custom
Daytona image and drop that line. The two commands it runs in the sandbox are
constants: nothing from a webhook or a work item is interpolated into a shell
command.

Deliveries are deduplicated on the event ID in this process's memory, with
"handled" and "in flight" tracked separately, so a retry that arrives
mid-drain gets a 503 and the retry of a delivery that raised is processed from
scratch. Run several workers and a retry may land on another one. Nothing
depends on it, because claiming a work item is atomic on the server and a
session's sandbox is get-or-create.

Anyone who can create a session in your workspace with this `environment_id`
gets a sandbox on your Daytona bill. The environment is the unit of trust.
