# Docker demo with memory: one container per session

Run managed-agent sessions on your own hardware with a memory store that
persists across them. The host polls a self-hosted environment with the
`ant` CLI and starts one Docker container per claimed session. The container
downloads the session's memory store to `/mnt/memory/<store-slug>`, serves
the agent's tools, syncs memory edits back while the session runs, and
exits. The server keeps the memories, so containers are disposable.

It is the [`docker/`](../docker/) demo plus two things: the container runs
the Python SDK's `EnvironmentWorker` (which does the memory download and
sync), and the environment key never enters a container.

## How to use it

Needs Docker, `jq`, the [`ant` CLI](https://platform.claude.com/docs/en/cli-sdks-libraries/cli/quickstart)
2.0 or later (`brew install anthropics/tap/ant`), and `ant auth login` once
(or `ANTHROPIC_API_KEY` exported in your shell). No Python on the host: the
SDK lives in the image.

```sh
cd managed-agents/self-hosted-sandboxes/docker-memory
claude "help me set up and run this self-hosted sandbox memory demo"
```

Or by hand. One-time setup, from this directory:

```sh
ant apply .         # creates the memory store, self-hosted environment, and agent; records their IDs in claude-lock.json
cp .env.example .env
# Mint a key for that environment in the Console (Environments -> it -> Keys)
# and set ANTHROPIC_ENVIRONMENT_KEY= in .env
```

[`ant apply`](https://platform.claude.com/docs/en/cli-sdks-libraries/cli/apply)
reads one file per resource: the agent from `agents/memory-demo.md`, whose
frontmatter is the configuration and whose prose is the system prompt, the
environment from `environments/self-hosted.yaml`, and the store from
`memory_stores/user-preferences.yaml`. It shows the plan and creates all
three once you approve. To change the agent later, edit its file and run
`ant apply` again: it publishes a new version of the same agent, because
`claude-lock.json` remembers which resources these files became. This
repository ignores that file, since every reader creates their own
resources. In a project of your own, commit it.

Sandbox side, leave running:

```sh
./start.sh          # builds the image, then polls the environment for sessions
```

Control plane, from any other terminal or machine with the same
`claude-lock.json`. Read the three IDs out of the lockfile by the file that
declares each resource, then create a session on the environment with the
store attached and a first message:

```sh
agent=$(jq -r '.resources["./agents/memory-demo.md"].id' claude-lock.json)
environment=$(jq -r '.resources["./environments/self-hosted.yaml"].id' claude-lock.json)
store=$(jq -r '.resources["./memory_stores/user-preferences.yaml"].id' claude-lock.json)
ant beta:sessions create --agent "$agent" --environment-id "$environment" \
  --resource "{type: memory_store, memory_store_id: $store, access: read_write}" \
  --initial-event "{type: user.message, content: [{type: text, text: 'Remember that I indent with tabs, 3 wide.'}]}"
```

`start.sh` logs `[on-work] session=sesn_... (starting)` followed by the
container's own log: `downloaded N memories ... -> /mnt/memory/user-preferences`,
the tool calls, and `session idle after end_turn for 60s; stopping` before
the container exits. Then prove the memory outlived it: run the same command
with `text: 'What do you know about my preferences?'`. A fresh container
downloads the store and the agent answers from it. What the server holds:

```sh
ant beta:memory-stores:memories list --memory-store-id "$store" --view full
```

`access: read_only` attaches the store for sessions that may read but never
write (the file tools refuse writes under that mount). A different
`memory_store_id` is a blank slate the first store's sessions never see:
one store per end user is the pattern.

One poller serves one session at a time: the CLI stops a work item as soon
as its `--on-work` script returns, so `on-work.sh` stays attached to the
container until it exits. Run `./start.sh` in as many terminals or on as
many hosts as you want concurrent sessions. The environment is a queue and
spreads sessions across them.

## How it works

| | |
|---|---|
| `agents/memory-demo.md`, `environments/self-hosted.yaml`, `memory_stores/user-preferences.yaml` | The agent, self-hosted environment, and memory store, as files for `ant apply`. The agent pins `tools: [{type: agent_toolset_20260401}]`, the toolset `worker.py` serves. A server-default toolset includes tools the worker does not own and the session stalls (`tool 'repl' not owned by this runner`). |
| `start.sh` | Host. Builds the image, execs `ant beta:worker poll --on-work on-work.sh` with the environment ID from `claude-lock.json` and the environment key from `.env`. |
| `on-work.sh` | Host, once per claimed work item. Reads the item's per-session `secret` off stdin and runs an attached `--rm` container with only that secret, returning when it exits. Refuses items that carry no secret. `SANDBOX_DOCKER_RUN_ARGS` adds `docker run` flags. |
| `Dockerfile`, `worker.py` | Container. `python:3.12-slim` + the `anthropic` SDK (1.9.0 or later) + `rg`/`git`/`curl`/`jq`. `worker.py` pulls the sessions token out of the secret and calls `EnvironmentWorker.handle_item()`: memory download and sync, tool dispatch, lease heartbeat, force-stop on exit. |

Three credentials, three blast radii. Your org credential (`ant auth login`
or `ANTHROPIC_API_KEY`) runs `ant apply` and creates sessions, and never
reaches the sandbox host. The environment key lives only in the `start.sh`
poller and can only claim work. Each container holds only its session's
token, so an agent that reads its own environment (it runs arbitrary bash)
cannot claim other sessions' work or read their memories. The memory
endpoints reject the environment key outright. The trade-off: the skills
API takes the environment key and not the token, so an agent with skills
runs without them here (the worker logs the failed download and carries
on). If you need skills, pass the key in as `docker/` does and accept its
weaker isolation, or bake the skill files into the image.

One container per session is what keeps memories apart. A store mounts at
a fixed path derived from its name (`/mnt/memory/user-preferences`), and
the agent addresses that exact path, so two sessions on one filesystem
would read and overwrite each other's directory. A fresh container gives
each session its own mount, clean even after a crash. Only `/workspace`
persists, on a per-session volume (`shs-mem-ws-<session_id>`) that is never
removed automatically: `docker volume rm` dead sessions' volumes.

## How sync behaves

The SDK downloads the store before the session's tools run, reconciles the
directory with the server every 15s (checked after each tool call, tunable
via `memory_sync_interval` on `EnvironmentWorker`) plus once at a clean end,
gives a session that dies mid-run a bounded push-only flush, and removes the
directory on teardown. Reconcile is per file: local-only changes upload,
remote-only changes download, a same-file conflict takes the server version
with a warning. Uploads carry a `content_sha256` precondition, so two
sessions sharing a store merge cleanly when they write different files and
a lost race on the same file drops the loser's push instead of corrupting
it. A local delete propagates only after the file has stayed gone for 30s
and a re-check, so a wiped directory re-downloads instead of emptying the
store. The `.anthropic-memory-store` marker in each mount is how the SDK
decides to trust the folder. It never syncs, and agents can ignore it.
