# Docker demo: one container per session

Run managed-agent sessions on hardware you control. The host runs
`ant beta:worker poll` against a self-hosted environment, and for each
claimed session its `--on-work` script runs a short-lived Docker container
whose entrypoint is `ant beta:worker run`. That container downloads the
agent's skills, serves the session's tools (`bash`, `read`, `write`, `edit`,
`glob`, `grep`), heartbeats the work-item lease, and exits 60s after the
session idles. Nothing is exposed to the internet: the poller long-polls
the API.

## How to use it

Needs Docker, `jq`, the [`ant` CLI](https://platform.claude.com/docs/en/cli-sdks-libraries/cli/quickstart)
2.0 or later (`brew install anthropics/tap/ant`), and `ant auth login` once
(or `ANTHROPIC_API_KEY` exported in your shell).

```sh
cd managed-agents/self-hosted-sandboxes/docker
claude "help me set up and run this self-hosted sandbox demo"
```

Or by hand. One-time setup, from this directory:

```sh
ant apply .          # creates the self-hosted environment + agent, records their IDs in claude-lock.json
cp .env.example .env
# Mint a key for that environment in the Console (Environments -> it -> Keys)
# and set ANTHROPIC_ENVIRONMENT_KEY= in .env
```

[`ant apply`](https://platform.claude.com/docs/en/cli-sdks-libraries/cli/apply)
reads the agent from `agents/sandbox-demo.md`, whose frontmatter is the
configuration and whose prose is the system prompt, and the environment from
`environments/self-hosted.yaml`. It shows the plan and creates both once you
approve. To change the agent later, edit its file and run `ant apply` again:
it publishes a new version of the same agent, because `claude-lock.json`
remembers which resources these files became. This repository ignores that
file, since every reader creates their own resources. In a project of your
own, commit it.

Sandbox side, leave running:

```sh
./start.sh           # builds the image, then polls the environment for sessions
```

Control plane, from any other terminal or machine with the same
`claude-lock.json`. The IDs come out of the lockfile by the file that
declares each resource:

```sh
agent=$(jq -r '.resources["./agents/sandbox-demo.md"].id' claude-lock.json)
environment=$(jq -r '.resources["./environments/self-hosted.yaml"].id' claude-lock.json)
ant beta:sessions create --agent "$agent" --environment-id "$environment" \
  --initial-event '{type: user.message, content: [{type: text, text: "Which tools do you have? Try each one."}]}'
```

`start.sh` logs `[on-work] session=sesn_... (starting)` followed by the
container's own log (`downloaded skill ...`, `executing tool ...`) until it
prints `session idle after end_turn; stopping` and the container exits.
Send the session another message (`ant beta:sessions:events send`) and a
new container picks it up with the same `/workspace`, which lives on a
per-session volume (`shs-ws-<session_id>`). `docker volume rm` dead
sessions' volumes.

One poller serves one session at a time: the CLI stops a work item as soon
as its `--on-work` script returns, so `on-work.sh` stays attached to the
container until it exits. Run `./start.sh` in as many terminals or on as
many hosts as you want concurrent sessions. The environment is a queue and
spreads sessions across them.

## How it works

| | |
|---|---|
| `agents/sandbox-demo.md`, `environments/self-hosted.yaml` | The agent and the self-hosted environment, as files for `ant apply`. The agent pins `tools: [{type: agent_toolset_20260401}]`, the toolset `ant beta:worker run` serves. A server-default toolset includes tools the worker does not own and the session stalls on them. |
| `start.sh` | Builds the image, execs `ant beta:worker poll --on-work on-work.sh` with the environment ID from `claude-lock.json` and the environment key from `.env`. |
| `on-work.sh` | Once per claimed work item: runs an attached `--rm` per-session container and returns when it exits. `SANDBOX_DOCKER_RUN_ARGS` adds `docker run` flags (resource limits, networks). |
| `Dockerfile` | `debian:12-slim` + `ant` (pinned by `ARG ANT_VERSION`, fetched for the image's architecture) + `rg`/`git`/`curl`/`jq`, `ENTRYPOINT ant beta:worker run`. Add whatever else your agents need. |

One credential everywhere: the environment key. The poller claims work with
it and `on-work.sh` passes it into each container, where `ant beta:worker
run` uses it for the session's event stream, the lease heartbeat, and the
skills download. An agent can read its container's environment (it runs
arbitrary bash), so here the containers limit the blast radius for the
host, not between sessions. The [`docker-memory/`](../docker-memory/)
variant shows the per-session token split that isolates sessions from each
other, and what it costs.
