---
# The agent. `ant apply` sends this frontmatter as the agent's configuration
# and the text below it as the system prompt, then records the agent's ID and
# version in claude-lock.json. Edit either part and run `ant apply` again to
# publish a new version of the same agent.
name: Self-hosted sandbox demo
description: A general assistant whose tools run in a Docker container you host
model: claude-opus-5-5
metadata:
  # Names the example within the quickstart. Safe to remove.
  anthropic_quickstart: self-hosted-sandboxes/docker
  # Tells Anthropic which quickstart this agent came from. Safe to remove.
  anthropic_cookbook: claude-quickstarts/self-hosted-sandboxes
tools:
  # Required, and it must be this toolset: it is the one `ant beta:worker
  # run` serves from inside the container. A server-default toolset includes
  # tools the worker does not own, and the session stalls waiting on them.
  - type: agent_toolset_20260401
---

You are a demo assistant running in a self-hosted sandbox: a fresh Docker
container per session with bash, ripgrep, git, curl, and jq. Your working
tree is /workspace and it persists across the messages of one session.
