# Modal: one Sandbox per session, started by a webhook

Run managed-agent sessions in [Modal](https://modal.com) Sandboxes. Two files:

- `modal_sandbox_webhook.py` is a Modal app. It receives Anthropic's
  `session.status_run_started` webhook, verifies it with
  `client.beta.webhooks.unwrap()`, drains the self-hosted environment's work
  queue with `client.beta.environments.work.poller(drain=True, auto_stop=False)`,
  and starts a Modal Sandbox per claimed session. A per-session `modal.Volume`
  is mounted at `/workspace`, so the agent's working tree and downloaded skills
  survive across sandbox restarts for the same session.
- `sandbox_runner.py` runs inside that Sandbox:
  `client.beta.environments.work.worker(...).handle_item()`. It builds the
  per-session tool context, downloads the agent's skills into
  `/workspace/skills/<name>/`, runs a `SessionToolRunner` (heartbeat, reconcile,
  event stream, `bash`/`read`/`write`/`edit`/`glob`/`grep` dispatch, result
  posting), and force-stops the work item on exit. [`../daytona/`](../daytona/)
  uses an identical copy.

The webhook is only a wake-up signal. Each delivery drains everything that is
queued, so one delivery recovers any that were missed.

## Where the key lives

The environment key stays in the webhook function. The agent in the Sandbox
runs arbitrary bash, so whatever the Sandbox holds, the agent can read. It
therefore gets the work item's per-session `secret` and nothing else: the
sessions token inside it is scoped to that one session, so a leaked one cannot
claim another session's work.

Two consequences:

- **Skills are not downloaded.** The skills API only accepts the environment
  key. The runner logs `failed to download skill` and carries on.
- **A work item with no secret is refused.** Some environments do not issue
  per-session secrets. The webhook force-stops such an item and logs
  `REFUSED`. To run it anyway with the environment key inside the Sandbox, add
  `ALLOW_ENVIRONMENT_KEY_IN_SANDBOX=true` to the Modal secret. Do that only
  when every session in the environment trusts every other. It also restores
  skill downloads.

## How to use it

Needs Python 3.12, `pip install modal` and `modal setup`, the
[`ant` CLI](https://platform.claude.com/docs/en/cli-sdks-libraries/cli/quickstart)
2.0 or later, `jq`, and
`ant auth login` once (or `ANTHROPIC_API_KEY` exported in your shell).

One-time setup, from `managed-agents/self-hosted-sandboxes/webhook-demo/`:

```sh
ant apply .          # creates the self-hosted environment + demo agent, records their IDs in claude-lock.json
jq -r '.resources["./environments/webhook-demo.yaml"].id' claude-lock.json    # the env_... ID the next step needs
# Mint a key for that environment in the Console (Environments -> it -> Keys)
```

[`ant apply`](https://platform.claude.com/docs/en/cli-sdks-libraries/cli/apply)
reads the agent from `agents/webhook-demo.md` and the environment from
`environments/webhook-demo.yaml`, shows the plan, and creates both once you
approve. The five webhook-started providers share that one directory, so run
it once whichever of them you deploy.

Deploy:

```sh
cd modal
modal secret create self-hosted-sandboxes-secrets \
    ANTHROPIC_WEBHOOK_SECRET=placeholder \
    ANTHROPIC_ENVIRONMENT_ID='env_...' \
    ANTHROPIC_ENVIRONMENT_KEY='sk-ant-oat...'
modal deploy modal_sandbox_webhook.py    # prints a *.modal.run URL
```

Register that URL in the Console (Manage -> Webhooks) for the event
`session.status_run_started`, in the same workspace as the environment. Copy
the `whsec_...` secret it issues, then re-create the Modal secret with it:

```sh
modal secret create self-hosted-sandboxes-secrets \
    ANTHROPIC_WEBHOOK_SECRET='whsec_...' \
    ANTHROPIC_ENVIRONMENT_ID='env_...' \
    ANTHROPIC_ENVIRONMENT_KEY='sk-ant-oat...' \
    --force
```

No redeploy is needed: secrets are read when a container starts.

Test, from this directory. The IDs come out of the lockfile by the file that
declares each resource:

```sh
lock=../webhook-demo/claude-lock.json
agent=$(jq -r '.resources["./agents/webhook-demo.md"].id' "$lock")
environment=$(jq -r '.resources["./environments/webhook-demo.yaml"].id' "$lock")
ant beta:sessions create --agent "$agent" --environment-id "$environment" \
  --initial-event '{type: user.message, content: [{type: text, text: "Which tools do you have? Try each one."}]}'
modal app logs self-hosted-sandboxes
# [webhook] event=session.status_run_started session_id=...
# [webhook] work=... session=... sandbox=sb-... (created)
```

The Sandbox's own output (the `[runner]` lines, starting with
`credential=per-session token`) shows in the Modal dashboard under
Apps -> self-hosted-sandboxes -> Sandboxes.

Editing either Python file needs a redeploy. Editing only the secret does not.
For a clean slate while iterating, `modal app stop self-hosted-sandboxes`
before you redeploy.

## Using the worker as a library

`client.beta.environments.work.worker(...)` composes the whole loop: poll, set
up the workdir and download the session agent's skills, run the tools while
heartbeating the work-item lease, force-stop on exit, loop. `.run()` is the
long-lived form, for your own poller process:

```python
import asyncio, os
from anthropic import AsyncAnthropic

environment_key = os.environ["ANTHROPIC_ENVIRONMENT_KEY"]

async def main() -> None:
    async with AsyncAnthropic(auth_token=environment_key) as client:
        await client.beta.environments.work.worker(
            environment_id=os.environ["ANTHROPIC_ENVIRONMENT_ID"],
            environment_key=environment_key,
            workdir="/workspace",
        ).run()

asyncio.run(main())
```

`.handle_item()` is the per-item form `sandbox_runner.py` uses. It reads the
`ANTHROPIC_*` env vars and services the one work item something else already
claimed.

`worker(...)` accepts the same tool type as `client.beta.messages.tool_runner`,
so you can filter or extend the defaults. `tools` is a factory called once per
claimed session with that session's tool context:

```python
from anthropic.lib.tools import beta_async_tool
from anthropic.lib.tools.agent_toolset import AgentToolContext, beta_agent_toolset_20260401

@beta_async_tool
async def fetch_url(url: str) -> str: ...

def tools(env: AgentToolContext):
    # drop grep, add a custom tool
    return [t for t in beta_agent_toolset_20260401(env) if t.name != "grep"] + [fetch_url]

client.beta.environments.work.worker(..., tools=tools)
```

## How it works

| | |
|---|---|
| `modal_sandbox_webhook.py` | POST only, 1 MiB body cap, signature check, then the SDK poller drains the queue. Skips any work item whose environment or ID shape is wrong. A live Sandbox for the session is reused. |
| `sandbox_runner.py` | Decodes the sessions token from `ANTHROPIC_WORK_SECRET`, builds the client with it, and calls `handle_item()`. |

Both images pin `anthropic>=2.0.0,<3`.

Idle policy is the SDK default: the runner exits 60s after
`session.status_idle` with `stop_reason: end_turn`, and any other event resets
the clock. The Sandbox has a one-hour hard timeout.

Deliveries are deduplicated on the event ID in the container's memory, with
"handled" and "in flight" tracked separately. That is best effort: Modal may
serve a retry from another container. Nothing depends on it, because claiming
a work item is atomic on the server and a session's Sandbox is get-or-create.

Anyone who can create a session in your workspace with this `environment_id`
gets a Sandbox on your Modal bill. The environment is the unit of trust.
