Agents on this profile fetch public web pages and summarize them. They should
need read access to the sites a task names, through curl, and nothing else.
