# NVIDIA OpenShell: one policy-governed sandbox per session

Run Claude Managed Agents sessions on hardware you control, with each
session's tools confined by a policy you write. Managed Agents sets its own
security boundary: the agent loop runs on Anthropic's servers, apart from the
sandbox where the agent's tool calls execute. In a self-hosted environment you
run that sandbox, and this demo adds another layer of control to it with
[NVIDIA OpenShell](https://docs.nvidia.com/openshell/latest/about/overview), an
open source (Apache 2.0) runtime for agents. OpenShell denies file and network
access that `policy.yaml` does not allow, enforces the policy outside the
agent's process, and logs its network decisions. The policy covers the sandbox
and nothing beyond it: `web_fetch`, `web_search`, and MCP servers run on
Anthropic's side and never pass through it.

The host runs `ant beta:worker poll` against a self-hosted environment, which
is a work queue that your own machines claim sessions from. For each claimed
session its `--on-work` script runs the worker, `ant beta:worker run`, inside
that session's OpenShell sandbox. Here a sandbox can reach six routes on
`api.anthropic.com` and no other host: four on its own session and two on work
items in its own environment. It can write files only under `/workspace` and
`/tmp`. The environment key never enters a sandbox: each worker gets its own
session's token, piped to it over stdin.

## How to use it

Needs Docker 28 or later, `jq` 1.6 or later, the [`ant` CLI](https://platform.claude.com/docs/en/cli-sdks-libraries/cli/quickstart)
2.0 or later (`brew install anthropics/tap/ant`), `ant auth login` once (or
`ANTHROPIC_API_KEY` exported in your shell), and OpenShell. OpenShell runs on
Linux 6.2 or later with the
[Landlock](https://docs.kernel.org/security/landlock.html) kernel feature
enabled, and on Apple silicon Macs through Docker Desktop with host networking
on and Enhanced Container Isolation off. Its
[support matrix](https://docs.nvidia.com/openshell/latest/about/support-matrix)
has the versions. Install 0.1.2, the release this demo was tested with (0.0.x
releases have a different CLI):

```sh
curl -LsSf https://raw.githubusercontent.com/NVIDIA/OpenShell/v0.1.2/install.sh | OPENSHELL_VERSION=v0.1.2 sh
openshell status     # expect "Status: Connected"
```

The installer adds a system package (with `sudo` on Linux, Homebrew on macOS)
and starts the gateway, the local service that creates sandboxes and keeps
their policies and logs. Then let Claude Code run the rest:

```sh
cd managed-agents/self-hosted-sandboxes/openshell
claude "help me set up and run this self-hosted sandbox demo"
```

Claude reads [`setup-skill.md`](./setup-skill.md) and walks you through it: ten
steps, from the host check to a policy for your own agent, each with the output
to expect, and a table of where OpenShell documents every policy field.

Or by hand. One-time setup, from this directory:

```sh
ant apply .          # creates the self-hosted environment + agent, records their IDs in claude-lock.json
cp .env.example .env
# Mint a key for that environment in the Console (Environments -> it -> Keys),
# then uncomment ANTHROPIC_ENVIRONMENT_KEY= in .env and set it
```

[`ant apply`](https://platform.claude.com/docs/en/cli-sdks-libraries/cli/apply)
reads the agent from `agents/openshell-demo.md`, whose frontmatter is the
configuration and whose prose is the system prompt, and the environment from
`environments/self-hosted.yaml`. It shows the plan and creates both once you
approve. To change the agent later, edit its file and run `ant apply` again:
it publishes a new version of the same agent, because `claude-lock.json`
remembers which resources these files became. This repository ignores that
file, since every reader creates their own resources. In a project of your
own, commit it.

Sandbox side, leave running:

```sh
./start.sh           # builds the image, then polls the environment for sessions
```

Control plane, from this directory in any other terminal, or on any machine
with the same `claude-lock.json`. The IDs come out of the lockfile by the file
that declares each resource. The prompt asks for two things the policy allows
and three it denies:

```sh
agent=$(jq -r '.resources["./agents/openshell-demo.md"].id' claude-lock.json)
environment=$(jq -r '.resources["./environments/self-hosted.yaml"].id' claude-lock.json)
session=$(ant beta:sessions create \
  --agent "$agent" \
  --environment-id "$environment" \
  --initial-event '{type: user.message, content: [{type: text, text: "Run each of these and report the exact result: echo hi > /workspace/hi.txt, echo hi > /tmp/hi.txt, echo hi > /etc/hi.txt, curl -sS https://example.com, curl -sS https://api.anthropic.com/v1/models"}]}' \
  --transform id \
  --raw-output)
```

`start.sh` logs `[on-work] session=sesn_... work=sesn_... sandbox=shs-...
(creating)` followed by the worker's own log (`executing tool ...`,
`dispatched tool ...`). About ten seconds after a sandbox starts, expect one
`level=WARN msg="stream disconnected; reconnecting"`: OpenShell reloads its
settings once at that point and closes the sandbox's open connections, and the
worker reconnects without losing a tool call. About a minute after the agent
finishes, the worker prints `session idle after end_turn; stopping`, and then
`[on-work] ... worker exited rc=0, stopping shs-...`. The agent's report is
ready as soon as the tool calls stop:

```sh
ant beta:sessions:events list \
  --session-id "$session" \
  --type agent.message \
  --transform 'content.#.text' \
  --format yaml
```

The two writes under `/workspace` and `/tmp` succeed. The other three fail in
three different ways:

| Command | What the agent sees | Why |
|---|---|---|
| `echo hi > /etc/hi.txt` | `Permission denied` | `/etc` is under `read_only`. |
| `curl -sS https://example.com` | `curl: (7) Failed to connect to example.com port 443` | No rule names the host, so `connect()` fails at once. |
| `curl -sS https://api.anthropic.com/v1/models` | `{"binary":"/usr/bin/curl","detail":"GET /v1/models not permitted by policy","error":"policy_denied",...}` | The host is allowed. The route is not one of the six, so OpenShell answers with its own HTTP 403. |

One poller serves one session at a time. A work item is the queue entry a
session gets each time it has something to run, and the CLI stops it as soon
as the `--on-work` script returns, so `on-work.sh` waits for the worker to
exit. Run `./start.sh` in as many terminals as you want concurrent sessions.
The environment is a queue and spreads sessions across them. More hosts work
too, but a sandbox lives on one host's gateway, so a follow-up message that
another host claims starts with an empty `/workspace`.

## The policy

`policy.yaml` has three parts:

- **`filesystem_policy`** lists the paths a process in the sandbox can open. A
  path that is not listed cannot be read either: `ls /` fails. File rules are
  fixed once a sandbox has started, so a change needs a new sandbox.
- **`landlock`** is the Linux kernel feature that enforces those paths. With
  `hard_requirement`, a sandbox does not start if the kernel cannot enforce
  them. The default, `best_effort`, starts it without them.
- **`network_policies`** has one rule: `/usr/local/bin/ant` and the processes
  it starts can send six method and path pairs to `api.anthropic.com:443`.
  `enforcement: enforce` blocks any other request to that host. The default,
  `audit`, logs a violation and lets it through.

The six routes are what `ant beta:worker run` calls for an agent with no
skills and no memory store, and `policy.yaml` says what each one is for. The
file has `SESSION_ID` and `ENVIRONMENT_ID` where those IDs go, and `on-work.sh`
fills them in before it creates the sandbox. OpenShell matches a request's
method and path and not its credentials. With a wildcard there, code in the
sandbox could use the same routes to move data to any other session it had a
credential for, including one in someone else's organization. The work ID in
the last two routes stays a wildcard, so the same reasoning applies to the
heartbeat and stop of other work items in this environment.

To read a method and path, OpenShell decrypts the sandbox's HTTPS requests to
that host and re-encrypts them on the way to Anthropic, so it sees the session
token. `ant`, `curl`, and `git` trust its certificate through `SSL_CERT_FILE`
and equivalents that OpenShell sets in the sandbox.

### What the policy does and does not cover

The agent runs arbitrary bash in the sandbox, so it can read whatever the
sandbox holds.

- **The agent's shell can reach the same six routes.** The `binaries` list
  matches the program that opens a connection or any of its parent processes,
  and the worker starts the agent's shell. Listing `/usr/local/bin/ant` does
  not separate the worker from the agent. The route list is what limits the
  agent, which is why `/v1/models` gets a 403 in the demo.
- **Treat the session token as readable by the agent.** It is in the worker's
  memory and the agent's shell runs as the same user. With it the agent can
  send its own session any event the token allows, not only tool results, and
  can stop its own work item.
- **Tools that run on Anthropic's side do not pass through the sandbox.** The
  agent file turns `web_fetch` and `web_search` off so that the sandbox is the
  agent's only route to the network. An MCP server you add is another route.
- **`/workspace` and `/tmp` are writable and executable.** The agent can write
  a program there and run it, under the same policy.
- **The gateway can overrule this file.** A global policy replaces every
  sandbox's policy, and automatic approval adds rules OpenShell drafts from
  blocked connections. Both are off by default.

### Read the network log

`on-work.sh` names each sandbox after the last 15 characters of its session ID
and labels it with the whole ID:

```sh
sandbox=$(openshell sandbox list --selector "session=$session" --names)
openshell logs "$sandbox" --source sandbox -n 500 | grep -E 'ALLOWED|DENIED' | grep -v SSH:
```

One line of each kind, with the timestamp prefix removed:

```
NET:OPEN [INFO] ALLOWED /usr/local/bin/ant(0) -> api.anthropic.com:443 [policy:claude_managed_agents engine:opa]
HTTP:POST [INFO] ALLOWED POST http://api.anthropic.com:443/v1/environments/env_.../work/sesn_.../heartbeat [policy:claude_managed_agents engine:l7]
NET:REFUSE [MED] DENIED example.com [reason:policy_dns_ineligible]
NET:OPEN [MED] DENIED /usr/bin/curl(0) -> example.com:443 [reason:transparent_tcp_policy_denied]
NET:OPEN [INFO] ALLOWED /usr/bin/curl(0) -> api.anthropic.com:443 [policy:claude_managed_agents engine:opa]
HTTP:GET [MED] DENIED GET http://api.anthropic.com:443/v1/models [policy:claude_managed_agents engine:l7] [reason:L7_REQUEST deny GET api.anthropic.com:443/v1/models reason=GET /v1/models not permitted by policy]
```

`NET:OPEN` is the decision on a connection: which program, host, and port.
`HTTP:` is the decision on one request inside an allowed connection. OpenShell
prints `http://` for a request it has decrypted, and the connection to
Anthropic is still TLS. The `DENIED api.anthropic.com:443 [reason:L7 tunnel
closed ... because policy changed ...]` lines ten seconds after each start are
the settings reload, not a refused request.

The log is a buffer in the gateway's memory, 2,000 lines per sandbox. It goes
when the gateway restarts or the sandbox is deleted, and a stop drops the last
half second. OpenShell's
[logging docs](https://docs.nvidia.com/openshell/latest/observability/accessing-logs)
cover durable export. Filesystem denials are not logged.

### Allow one more host

Network rules can change after a sandbox is created, whether it is running or
stopped. `on-work.sh` stopped this one when the worker exited, so add the rule,
then send the session a message, which restarts the sandbox:

```sh
openshell policy update "$sandbox" \
  --rule-name example \
  --binary /usr/bin/curl \
  --add-endpoint example.com:443:read-only:rest:enforce
ant beta:sessions:events send \
  --session-id "$session" \
  --event '{type: user.message, content: [{type: text, text: "I changed the policy to allow example.com. Run curl -sS -o /dev/null -w \"%{http_code}\" https://example.com and report the result."}]}'
```

The agent reports `200`. `read-only` allows `GET`, `HEAD`, and `OPTIONS`, so a
`POST` to the same host still gets a 403. A running sandbox loads a change
within about ten seconds (`--wait` blocks until it has, and times out on a
stopped one). The change belongs to that one sandbox and survives its stop and
start. To give it to every new session, add the rule to `policy.yaml`.

### Check a sandbox against `policy.yaml`

`openshell-prover`, installed with OpenShell, checks that one policy allows
nothing a second policy (the boundary) does not. With this session's copy of
`policy.yaml` as the boundary, it shows whether a sandbox has drifted from the
file in this repository:

```sh
sed -e "s/SESSION_ID/$session/" -e "s/ENVIRONMENT_ID/$environment/" policy.yaml > boundary.yaml
openshell sandbox get "$sandbox" --policy-only > sandbox.yaml
openshell-prover check sandbox.yaml --boundary boundary.yaml
```

```
result: exceeds_boundary
coverage: domains=filesystem,network_l4,network_rest,process,landlock
counterexample: network binary=- ancestor_binary=- binary_identity_required=false host=example.com:443 destination_ip=8.8.8.8 trusted_gateway=false protocol=rest method=GET path=/
```

It exits 1 and names a request the sandbox's policy allows and the file does
not. Take the rule out (`openshell policy update "$sandbox" --remove-rule
example`), run the last two commands again, and it prints `result:
within_boundary` and exits 0. It exits 3 when it cannot decide, so treat
anything but 0 as drift. The prover compares two policies. It says nothing
about what an agent did.

### Policy hooks

One `policy.yaml` for every session is where this demo stops. To decide each
session's policy instead, set `ON_WORK_HOOK` to a program of yours before
`./start.sh`. `on-work.sh` then calls it at four points, with the poller's
IDs in its environment and the environment key already gone:

| Call | When | Its answer |
|---|---|---|
| `admit` | Before anything is created. The session token is on its stdin, to read the session with. | Exit non-zero to refuse the session. Print extra sandbox labels, one `key=value` per line. Later calls get them in `ON_WORK_LABELS`. |
| `policy <file>` | When the session needs a new sandbox, in place of filling in `policy.yaml` | Write the sandbox's policy to `<file>`. Exit non-zero and no sandbox is created. |
| `verify <file>` | Before a stopped sandbox is restarted or a running one reused, and right after a new one is created. `<file>` holds the policy the gateway reports for it. | 0: use it. 1: delete it and make a new one, `/workspace` included (a new sandbox that gets this answer refuses the session instead). Anything else refuses the session. |
| `start` | Just before the worker starts | Exit non-zero to refuse the session. |

While a hook decides, `on-work.sh` holds a lock per session (`flock`, under
`ON_WORK_LOCK_DIR`), so a redelivered work item cannot replace a sandbox
that another run is starting a worker in. Three more variables go with a
hook: `SANDBOX_BASE_URL`, the API as the sandbox reaches it (default
`ANTHROPIC_BASE_URL`), `SANDBOX_MAX_IDLE` (default `60s`), and
`SANDBOX_APP_LABEL` (default `shs-openshell`).
[`../openshell-policy/`](../openshell-policy/) is a hook that grows,
promotes and shrinks each kind of agent's policy inside a signed ceiling,
with the prover deciding every change.

## How it works

| | |
|---|---|
| `agents/openshell-demo.md`, `environments/self-hosted.yaml` | The agent and the self-hosted environment, as files for `ant apply`. The agent pins `tools: [{type: agent_toolset_20260401}]`, the toolset `ant beta:worker run` serves, and turns off `web_fetch` and `web_search`. |
| `policy.yaml` | What a sandbox may open and reach, with placeholders for the session and environment IDs. |
| `setup-skill.md` | The setup walkthrough Claude Code follows, and the index to OpenShell's policy reference. To load it as a skill in any session, copy it to `~/.claude/skills/openshell-sandbox/SKILL.md`. It still runs from this directory. It is not named `skill.md` because `ant apply .` takes a directory holding that file for a skill resource. |
| `start.sh` | Host. Checks the gateway answers, builds the image, execs `ant beta:worker poll --on-work on-work.sh` with the environment ID from `claude-lock.json` and the environment key from `.env`. |
| `on-work.sh` | Host, once per claimed work item. Takes the session token out of the item's `secret` on stdin, creates or restarts the session's sandbox, pipes the token to `ant beta:worker run` inside it, and stops the sandbox when the worker exits. Refuses items that carry no token. `SANDBOX_CREATE_ARGS` adds `openshell sandbox create` flags. The demo sets no CPU, memory, or disk limit: `--cpu` and `--memory` add the first two, and rootless Docker without cgroup delegation accepts both and enforces neither. |
| `Dockerfile` | `debian:12-slim` + `ant` (pinned by `ARG ANT_VERSION` and checked against a pinned SHA-256) + `rg`/`git`/`curl`/`jq`, a non-root user, and `/workspace`. No entrypoint, because OpenShell ignores it. Add whatever else your agents need. |

Three credentials, three blast radii. Your org credential (`ant auth login`
or `ANTHROPIC_API_KEY`) runs `ant apply` and creates sessions. The sandbox host
does not need it, and `start.sh` drops it from the poller's environment. The
environment key stays on the host, in `.env`, the poller, and the first lines
of `on-work.sh`. It can claim any session queued to this environment and act as
that session's worker. Each sandbox holds only a token
[issued for its one session](https://platform.claude.com/docs/en/managed-agents/self-hosted-sandboxes-security).

The token arrives inside the work item's `secret`, which bundles it with other
tokens the worker does not use. `on-work.sh` keeps the one, drops the rest,
and `ant beta:worker run` reads the result from `--work-secret-file
/dev/stdin`. The `ant` that reads it is the copy in the image, which the
`Dockerfile` pins at 2.0.0. The token is never in a file, on a command line, in
the sandbox definition the gateway stores, or in the worker's environment.

An agent with skills runs without them here: the policy has no route for the
skills API, so the worker logs the failed download and carries on. A route
alone may not fix that, because [`docker-memory/`](../docker-memory/) found
that API refuses the session token. Bake the skill files into the image
instead. That demo is also the one to read for memory stores.

The sandbox belongs to the session, not to the work item. `on-work.sh` stops it
when the worker exits, which kills every process inside and keeps `/workspace`
and `/tmp`. Send the session another message and a new work item restarts the
same sandbox with a new token. Creating or restarting one took under a second
in testing.

The agent runs as the same user as the process that holds the sandbox open, and
killing that process puts the sandbox in `Error`. `on-work.sh` then deletes the
sandbox, `/workspace` included. Stopped sandboxes are never removed
automatically. This deletes them all, running ones included, with their logs:

```sh
openshell sandbox delete $(openshell sandbox list --selector app=shs-openshell --names)
```

If `on-work.sh` exits non-zero (no gateway, an image the gateway cannot find, a
policy OpenShell rejects), the poller stops that work item and nothing retries
it. The session is left waiting on its tool call and rejects a new
`user.message` with a 400. Fix the cause and create a new session.

This demo uses OpenShell's Docker driver, which runs sandboxes as containers on
the gateway's own host, and it has only been run there. The
[Kubernetes](https://docs.nvidia.com/openshell/latest/kubernetes/setup) and
[MicroVM](https://docs.nvidia.com/openshell/latest/how-it-works/sandboxes/runtimes)
drivers need changes to it: both use `/sandbox` as the working directory, not
the image's `WORKDIR`, and a cluster pulls the image from a registry.
