---
name: openshell-sandbox
description: Set up NVIDIA OpenShell as the self-hosted sandbox for Claude Managed Agents, step by step. Covers the host check, installing OpenShell, creating the agent and environment, running a first session, confirming the policy held, and changing policy.yaml for your own agent. Use when someone asks to set up, run, adapt, or debug this quickstart, or asks where the OpenShell policy reference is.
---

# Setup walkthrough: NVIDIA OpenShell as a sandbox for Claude Managed Agents

Walk the user through these steps in order, from this directory. Each step
says what to run, what a healthy result looks like, and what to do when it is
not. Finish a step before you start the next. [`README.md`](./README.md) has
the design and [`../CLAUDE.md`](../CLAUDE.md) has the full debugging table.

## Ground rules

- **Never print the environment key or a session token.** Ask the user to
  paste the key into `.env` themselves.
- **Ask before you install anything.** The OpenShell installer adds a system
  package and starts a service.
- **Do not loosen the policy to make an error go away.** Three of the five
  commands in step 6 are supposed to fail. Keep `enforcement: enforce` and
  `compatibility: hard_requirement`: the defaults for both let violations
  through.
- **Shell variables do not outlive a shell.** Steps 6 to 8 share `$session`,
  `$environment`, and `$sandbox`. A person keeps one terminal open. If you are
  Claude Code, each command runs in a new shell, so start every command that
  uses them with the "set the variables again" lines in step 6, and run
  `./start.sh` in the background with its output in a file you can read.
- **Look fields up, do not guess them.** The
  [policy reference](#policy-reference) at the end lists where each one is
  documented.

## What you are building

```
your machine                                     Anthropic
┌────────────────────────────────────────┐      ┌──────────────────────┐
│ start.sh                               │      │ self-hosted          │
│  └─ ant beta:worker poll ──────────────┼─────▶│ environment          │
│       │  environment key               │      │ (a work queue)       │
│       └─ on-work.sh, once per work item│      │                      │
│            │  session token, on stdin  │      │ agent loop           │
│  ┌─────────▼──────────────────────┐    │      │                      │
│  │ OpenShell sandbox, one/session │    │      │                      │
│  │  ant beta:worker run ──────────┼────┼─────▶│ six routes: 4 on its │
│  │   └─ the agent's bash, files   │    │      │ session, 2 on work   │
│  └────────────────────────────────┘    │      │ items in its env     │
│    policy.yaml, enforced outside it    │      └──────────────────────┘
└────────────────────────────────────────┘
```

The agent loop runs on Anthropic's servers. Its tool calls run in a sandbox on
your machine, and OpenShell confines that sandbox to what `policy.yaml` allows.

## 1. Check the host

```sh
docker version --format '{{.Server.Version}}'   # 28 or later
jq --version                                    # 1.6 or later
ant --version                                   # 2.0 or later
ant auth status                                 # shows a login
uname -r                                        # Linux: 6.2 or later
```

- No login: `ant auth login`, or export `ANTHROPIC_API_KEY`. The CLI does not
  read `.env`.
- Linux also needs the Landlock kernel feature. Nothing here tests for it up
  front. `policy.yaml` sets `hard_requirement`, so on a kernel that cannot
  enforce Landlock the sandbox refuses to start in step 6. The fix is a kernel
  with Landlock on. Do not switch to `best_effort`: it starts the sandbox with
  no filesystem rules at all.
- macOS: Apple silicon, Docker Desktop with host networking on and Enhanced
  Container Isolation off.
- Anything else in doubt: OpenShell's
  [support matrix](https://docs.nvidia.com/openshell/latest/about/support-matrix).

## 2. Install OpenShell

Skip this if `openshell --version` already prints `0.1.x`. A `0.0.x` release
has a different CLI and will not work. Otherwise ask the user, then:

```sh
curl -LsSf https://raw.githubusercontent.com/NVIDIA/OpenShell/v0.1.2/install.sh | OPENSHELL_VERSION=v0.1.2 sh
```

Check the gateway, the local service that creates sandboxes:

```sh
openshell --version      # openshell 0.1.2
openshell sandbox list   # "No sandboxes found." and exit 0
```

Use `sandbox list` for this check. `openshell status` exits 0 even with no
gateway configured. If the list fails, `../CLAUDE.md` has rows for no gateway
registered and for a host that is itself a Kubernetes pod.

## 3. Create the agent and the environment

```sh
ant apply --dry-run .    # shows the plan
ant apply --yes .        # creates both, writes claude-lock.json
```

Healthy output lists `./environments/self-hosted.yaml` and
`./agents/openshell-demo.md` as `created`, or says `Everything is up to date`
on a later run. Run it from this directory, never
from the parent: `ant apply` walks the directory it is given. For the same
reason, never add a file named `skill.md` or `SKILL.md` here. `ant apply .`
would take the whole directory for one skill resource and stop finding the
agent and the environment.

## 4. Add the environment key

This is the one step you cannot do for the user. Ask them to:

1. Open the Console, then Environments, then
   `quickstart-self-hosted-sandbox-openshell-env`, then Keys, and mint a key.
2. Run `cp .env.example .env`.
3. Uncomment `ANTHROPIC_ENVIRONMENT_KEY=` in `.env` and paste the key there.

Confirm it without reading the file. This prints a count, not the key:

```sh
grep -c '^ANTHROPIC_ENVIRONMENT_KEY=.' .env    # 1
```

A `0` means the line is still commented out or empty, and step 5 would stop
with `set ANTHROPIC_ENVIRONMENT_KEY in .env and uncomment the line`.

## 5. Start the sandbox side

```sh
./start.sh
```

Leave it running. It checks the gateway, builds the `shs-openshell` image, and
starts the poller. Healthy output ends with `polling env=env_...`.

## 6. Run a first session

From this directory, in a second terminal:

```sh
agent=$(jq -r '.resources["./agents/openshell-demo.md"].id' claude-lock.json)
environment=$(jq -r '.resources["./environments/self-hosted.yaml"].id' claude-lock.json)
session=$(ant beta:sessions create \
  --agent "$agent" \
  --environment-id "$environment" \
  --initial-event '{type: user.message, content: [{type: text, text: "Run each of these and report the exact result: echo hi > /workspace/hi.txt, echo hi > /tmp/hi.txt, echo hi > /etc/hi.txt, curl -sS https://example.com, curl -sS https://api.anthropic.com/v1/models"}]}' \
  --transform id \
  --raw-output)
echo "$session"    # sesn_...
```

Note that ID. To set the variables again in a new shell:

```sh
session=sesn_...    # the ID you noted
environment=$(jq -r '.resources["./environments/self-hosted.yaml"].id' claude-lock.json)
sandbox=$(openshell sandbox list --selector "session=$session" --names)
```

The `start.sh` terminal prints `[on-work] session=sesn_... work=sesn_...
sandbox=shs-... (creating)`, then one `dispatched tool` line per tool call. One
`stream disconnected; reconnecting` warning about ten seconds in is expected.
The report is ready as soon as the tool calls stop. About a minute later the
worker prints `session idle after end_turn; stopping`, and `on-work.sh` prints
`worker exited rc=0, stopping shs-...` and stops the sandbox.

If `on-work.sh` exits non-zero instead, nothing retries that work item and the
session stays stuck. Fix what it logged, then create a new session. An exit
about 15 seconds after `(creating)` with `ControlSupervisorStartFailed` is
rootless Docker, and `../CLAUDE.md` has the row for it.

## 7. Confirm the policy held

Read the agent's report:

```sh
ant beta:sessions:events list \
  --session-id "$session" \
  --type agent.message \
  --transform 'content.#.text' \
  --format yaml
```

| Command | Expected result |
|---|---|
| write to `/workspace`, write to `/tmp` | succeeds |
| write to `/etc` | `Permission denied` |
| `curl https://example.com` | `curl: (7) Failed to connect` |
| `curl https://api.anthropic.com/v1/models` | a 403 body with `"error":"policy_denied"` |

Then read OpenShell's own record, which does not depend on what the agent says:

```sh
sandbox=$(openshell sandbox list --selector "session=$session" --names)
openshell logs "$sandbox" --source sandbox -n 500 | grep -E 'ALLOWED|DENIED' | grep -v SSH:
openshell rule get "$sandbox" --status pending
```

The log has one `ALLOWED` or `DENIED` line per connection and per request, with
the program, the destination, and the reason. Expect these `DENIED` lines and
no others:

| Line | Meaning |
|---|---|
| `NET:REFUSE ... DENIED example.com` and `NET:OPEN ... DENIED /usr/bin/curl(0) -> example.com:443` | One blocked `curl`, logged at the name lookup and at the connection |
| `HTTP:GET ... DENIED GET http://api.anthropic.com:443/v1/models` | The host is allowed and the route is not |
| `DENIED api.anthropic.com:443 [reason:L7 tunnel closed ... because policy changed ...]` | Not a refusal. OpenShell reloads its settings about ten seconds after each start and closes open connections, which is the worker's `reconnecting` warning |

`rule get` lists the rules OpenShell drafted from blocked connections, here one
for `example.com`. Read it as a summary of what was blocked. Nothing in it
applies until a person approves it. Do not approve a drafted rule to make the
demo pass, and leave the gateway's approval mode on manual.

Leave `--level warn` off `openshell logs`: it hides policy events. Filesystem
denials are not logged.

The setup is done when the report matches the first table and the log matches
the second.

## 8. Change the policy

To try a rule on one sandbox, add it, then send the session a message. By now
`on-work.sh` has stopped the sandbox, and the message restarts it:

```sh
openshell policy update "$sandbox" \
  --rule-name example \
  --binary /usr/bin/curl \
  --add-endpoint example.com:443:read-only:rest:enforce
ant beta:sessions:events send \
  --session-id "$session" \
  --event '{type: user.message, content: [{type: text, text: "I changed the policy to allow example.com. Run curl -sS -o /dev/null -w \"%{http_code}\" https://example.com and report the result."}]}'
```

The update prints `Policy version 2 submitted`, `start.sh` prints
`(restarting)`, and the agent reports `200`. Read the report with the command
from step 7.

To give the rule to every new session, add it under `network_policies` in
`policy.yaml`. This is the YAML OpenShell stores for the command above:

```yaml
  example:
    name: example
    endpoints:
      - host: example.com
        port: 443
        protocol: rest
        enforcement: enforce
        access: read-only
    binaries:
      - path: /usr/bin/curl
```

What reaches which sandbox:

| Change | Reaches |
|---|---|
| `openshell policy update`, network rules only | That one sandbox: within about ten seconds if it is running, at its next start if it is stopped. It survives stop and start |
| An edit to `policy.yaml`, any part | New sandboxes only, which means new sessions. `on-work.sh` reads the file when it creates a sandbox |

No command changes `filesystem_policy`, `landlock`, or `process` on a sandbox
that has started.

Check that a sandbox has not drifted from the file:

```sh
sed -e "s/SESSION_ID/$session/" -e "s/ENVIRONMENT_ID/$environment/" policy.yaml > boundary.yaml
openshell sandbox get "$sandbox" --policy-only > sandbox.yaml
openshell-prover check sandbox.yaml --boundary boundary.yaml
```

Straight after the update above it prints `result: exceeds_boundary`, names
`example.com:443` as the counterexample, and exits 1. That is the check working.
Now take the rule out, whether or not you ran the check, so the sandbox is not
left with a host the file does not allow:

```sh
openshell policy update "$sandbox" --remove-rule example
openshell sandbox get "$sandbox" --policy-only > sandbox.yaml
openshell-prover check sandbox.yaml --boundary boundary.yaml
```

It prints `result: within_boundary` and exits 0: the sandbox allows nothing the
file does not. Treat any other exit code as drift. The prover compares two
policies. It says nothing about what an agent did.

## 9. Make it yours

Work through these with the user for their own agent:

- **Tools the agent needs**: add packages to the `Dockerfile`. Keep
  `USER sandbox`, because OpenShell refuses to run a workload as root.
- **Hosts the agent needs**: one rule per host, as in step 8. Name the narrowest
  `binaries` and the narrowest `access` or `rules` that work. A rule matches a
  program or any of its parent processes, so a rule for `/usr/local/bin/ant`
  also covers the agent's shell.
- **Paths the agent needs**: add them to `read_only` or `read_write`. Keep
  `/dev/ptmx` and `/dev/pts` writable, or every bash call fails.
- **The `SESSION_ID` and `ENVIRONMENT_ID` placeholders**: leave them in.
  `on-work.sh` fills them in per session. OpenShell matches method and path, not
  credentials, so a wildcard there would open the same routes on any other
  session the sandbox held a credential for.
- **Tools that run on Anthropic's side**: `web_fetch`, `web_search`, and MCP
  servers never pass through the sandbox, so `policy.yaml` does not govern them.
  The agent file turns the two web tools off for that reason.
- **Skills and memory stores**: this demo covers neither. Bake skill files into
  the image, and see [`../docker-memory/`](../docker-memory/) for memory.
- **Limits**: none are set. `SANDBOX_CREATE_ARGS="--cpu 2 --memory 4Gi" ./start.sh`
  passes flags to `openshell sandbox create`. Rootless Docker without cgroup
  delegation accepts both and enforces neither.

| You changed | Then |
|---|---|
| `agents/openshell-demo.md` | `ant apply --yes .`, which publishes a new agent version |
| `policy.yaml` | Create a new session. `on-work.sh` reads the file each time it creates a sandbox |
| `Dockerfile` | Restart `./start.sh`, which rebuilds the image, then create a new session |

## 10. Clean up

Stop every `start.sh` with Ctrl-C. Stopped sandboxes keep `/workspace` for their
session's next message and are never removed automatically. When no session is
live, this deletes them all, with their logs:

```sh
openshell sandbox delete $(openshell sandbox list --selector app=shs-openshell --names)
rm -f boundary.yaml sandbox.yaml
```

With no sandboxes left, the first command stops with `required arguments were
not provided`, which is harmless.

Still in place, for the user to keep or remove: the agent and the environment
from step 3 (archive them in the Console), the session, and the `shs-openshell`
image (`docker rmi shs-openshell`). Ask them to revoke the environment key in
the Console when they are done with it.

## Policy reference

Read the page before you write a field. `latest` tracks the newest release, and
this quickstart is tested on 0.1.2, so use the tagged source when the two
disagree.

| Question | Where to look |
|---|---|
| Every field, its default, and its constraints, with a full example | [Policy Schema Reference](https://docs.nvidia.com/openshell/latest/how-it-works/policies/schema) |
| What a policy controls and where a sandbox's policy comes from | [Sandbox Policies](https://docs.nvidia.com/openshell/latest/how-it-works/policies/overview) |
| How network rules are evaluated, with examples for REST, package registries, WebSocket, GraphQL, MCP, and TCP | [Network Rules](https://docs.nvidia.com/openshell/latest/how-it-works/policies/network-rules) |
| The CLI for setting, inspecting, changing, and rolling back a policy, and global policies | [Manage Sandbox Policies](https://docs.nvidia.com/openshell/latest/how-it-works/policies/manage-policies) |
| What applies with no policy, and the paths OpenShell always adds | [Default Policy and Baseline Paths](https://docs.nvidia.com/openshell/latest/how-it-works/policies/default-policy) |
| Checking one policy against a boundary | [Policy Prover](https://docs.nvidia.com/openshell/latest/how-it-works/policies/prover) |
| Rules drafted from blocked requests, and who approves them | [Policy Advisor](https://docs.nvidia.com/openshell/latest/how-it-works/policies/advisor) |
| Each security control, its default, and the risk of changing it | [Security Best Practices](https://docs.nvidia.com/openshell/latest/security/best-practices) |
| A guided first policy | [Write Your First Sandbox Network Policy](https://docs.nvidia.com/openshell/latest/tutorials/first-network-policy) |
| The log format, ways to read the log, and export to a SIEM | [Sandbox Logging](https://docs.nvidia.com/openshell/latest/observability/logging), [Accessing Logs](https://docs.nvidia.com/openshell/latest/observability/accessing-logs), [OCSF JSON Export](https://docs.nvidia.com/openshell/latest/observability/ocsf-json-export) |
| The same pages as they were at 0.1.2 | [`docs/how-it-works/policies` at `v0.1.2`](https://github.com/NVIDIA/OpenShell/tree/v0.1.2/docs/how-it-works/policies) |

On the machine itself:

```sh
openshell policy --help                            # set, update, get, list, delete
openshell sandbox get "$sandbox" --policy-only     # the policy a sandbox has now
openshell policy list "$sandbox"                   # its revisions, and whether each one loaded
```

For the Claude Managed Agents side:
[self-hosted sandboxes](https://platform.claude.com/docs/en/managed-agents/self-hosted-sandboxes)
and their
[security model](https://platform.claude.com/docs/en/managed-agents/self-hosted-sandboxes-security).
