# Vercel: one Sandbox per session, started by a webhook

Run managed-agent sessions in [Vercel Sandboxes](https://vercel.com/docs/vercel-sandbox).
A Vercel Function (`api/webhook.ts`) receives Anthropic's
`session.status_run_started` webhook, verifies it with
`client.beta.webhooks.unwrap()`, drains the self-hosted environment's work
queue, and for each claimed session acks it, creates a Vercel Sandbox, uploads
`runner/runner.mjs`, and starts it detached. The runner is the TypeScript SDK's
`EnvironmentWorker.handleItem()` with the default toolset (`bash`, `read`,
`write`, `edit`, `glob`, `grep`) against the sandbox's real filesystem.

The webhook is only a wake-up signal. Each delivery drains everything that is
queued, so one delivery recovers any that were missed. A bad work item is
logged and skipped, so it cannot wedge the rest of the queue.

## Where the key lives

The environment key stays in the function. The agent in the Sandbox runs
arbitrary bash, so whatever the Sandbox holds, the agent can read. It therefore
gets the work item's per-session `secret` and nothing else: the sessions token
inside it is scoped to that one session, so a leaked one cannot claim another
session's work.

A work item with no secret is refused. Some environments do not issue
per-session secrets. The function force-stops such an item and logs `REFUSED`.
To run it anyway with the environment key inside the Sandbox, set
`ALLOW_ENVIRONMENT_KEY_IN_SANDBOX=true` with `vercel env add`. Do that only when
every session in the environment trusts every other.

## How to use it

Needs Node 20+, the [Vercel CLI](https://vercel.com/docs/cli) (`npm i -g vercel`),
the [`ant` CLI](https://platform.claude.com/docs/en/cli-sdks-libraries/cli/quickstart)
2.0 or later, `jq`, and
`ant auth login` once (or `ANTHROPIC_API_KEY` exported in your shell).

One-time setup, from `managed-agents/self-hosted-sandboxes/webhook-demo/`:

```sh
ant apply .          # creates the self-hosted environment + demo agent, records their IDs in claude-lock.json
jq -r '.resources["./environments/webhook-demo.yaml"].id' claude-lock.json    # the env_... ID the next step needs
# Mint a key for that environment in the Console (Environments -> it -> Keys)
```

[`ant apply`](https://platform.claude.com/docs/en/cli-sdks-libraries/cli/apply)
reads the agent from `agents/webhook-demo.md` and the environment from
`environments/webhook-demo.yaml`, shows the plan, and creates both once you
approve. The five webhook-started providers share that one directory, so run
it once whichever of them you deploy.

Deploy:

```sh
cd vercel
npm install
vercel link
vercel env add ANTHROPIC_ENVIRONMENT_ID     # the env_... ID from the setup step
vercel env add ANTHROPIC_ENVIRONMENT_KEY
vercel env add ANTHROPIC_WEBHOOK_SECRET     # any placeholder for now
vercel deploy --prod                        # prints https://<project>.vercel.app
```

Register `https://<project>.vercel.app/api/webhook` in the Console (Manage ->
Webhooks) for the event `session.status_run_started`, in the same workspace as
the environment. Copy the `whsec_...` secret it issues, then:

```sh
vercel env rm ANTHROPIC_WEBHOOK_SECRET production
vercel env add ANTHROPIC_WEBHOOK_SECRET production
vercel deploy --prod
```

Test, from this directory. The IDs come out of the lockfile by the file that
declares each resource:

```sh
lock=../webhook-demo/claude-lock.json
agent=$(jq -r '.resources["./agents/webhook-demo.md"].id' "$lock")
environment=$(jq -r '.resources["./environments/webhook-demo.yaml"].id' "$lock")
ant beta:sessions create --agent "$agent" --environment-id "$environment" \
  --initial-event '{type: user.message, content: [{type: text, text: "Which tools do you have? Try each one."}]}'
vercel logs <project>.vercel.app
# [webhook] event=session.status_run_started session_id=...
# [webhook] acked work=... session=... sandbox=sbx_... (created)
```

The Sandbox's own output (the `[runner]` lines, starting with
`credential=per-session token`) shows under the project's Observability ->
Sandboxes tab. The function also copies the runner's first 30 seconds of output
into its own log, so a crash on start is visible from `vercel logs` alone.

## Using the worker as a library

`client.beta.environments.work.worker(...)` composes the whole loop: poll, set
up the workdir and download the session agent's skills, run the tools while
heartbeating the work-item lease, force-stop on exit, loop. `.run()` is the
long-lived form, for your own poller process:

```ts
import Anthropic from "@anthropic-ai/sdk";

const environmentKey = process.env.ANTHROPIC_ENVIRONMENT_KEY!;
const client = new Anthropic({ authToken: environmentKey });
const ctrl = new AbortController();
process.once("SIGTERM", () => ctrl.abort());

await client.beta.environments.work
  .worker({
    environmentId: process.env.ANTHROPIC_ENVIRONMENT_ID!,
    environmentKey,
    workdir: "/workspace",
    signal: ctrl.signal,
  })
  .run();
```

`.handleItem()` is the per-item form `runner/runner.mjs` uses. It reads the
`ANTHROPIC_*` env vars and services the one work item something else already
claimed.

`worker(...)` accepts the same tool type as `client.beta.messages.toolRunner`,
so you can filter or extend the defaults. `tools` is a factory called once per
claimed session with that session's tool context:

```ts
import { betaZodTool } from "@anthropic-ai/sdk/helpers/beta/zod";
import { betaAgentToolset20260401 } from "@anthropic-ai/sdk/tools/agent-toolset/node";

client.beta.environments.work.worker({
  // ...
  tools: (ctx) => [...betaAgentToolset20260401(ctx).filter((t) => t.name !== "grep"), myZodTool],
});
```

## How it works

| | |
|---|---|
| `api/webhook.ts` | Only `POST` is exported. 1 MiB body cap, signature check, then poll → ack until the queue is empty (25 items at most). Skips any work item whose environment or ID shape is wrong. |
| `runner/runner.mjs` | Decodes the sessions token from `ANTHROPIC_WORK_SECRET`, builds the client with it, and calls `handleItem()`. |
| `vercel.json` | `maxDuration: 60` for the function, and `includeFiles` so the runner source ships with it. |

Both the function and the in-sandbox `npm install` use
`@anthropic-ai/sdk ^1.0.0`, so the worker API inside the sandbox matches the
one the function was built against.

- `Sandbox.create()`, `writeFiles()`, and `npm install` take 15 to 25 seconds
  before the function responds. The runner itself is detached. To cut about
  10 seconds from cold start, bundle `runner/runner.mjs` with esbuild and
  upload the bundle.
- **Sandbox reuse.** Vercel Sandbox has no tag or get-by-name API, so reuse
  needs external state. With a [Vercel KV](https://vercel.com/storage/kv) store
  attached (`KV_REST_API_URL` and `KV_REST_API_TOKEN` set), the function
  records `session_id → sandbox_id`, reuses a running sandbox on the next
  `run_started`, and calls `extendTimeout()` so an active session keeps its VM
  across turns. Without KV every delivery creates a fresh sandbox.
  `SessionToolRunner` dedups tool calls, so a duplicate runner is wasteful, not
  wrong.
- **Working directories.** The function creates `/mnt/session` and `/workspace`
  when the sandbox starts and uses `/workspace` as the workdir, like the other
  variants. They are plain directories, not persistent volumes: Vercel Sandbox
  has no volume API, so the working tree is gone when the sandbox stops.
- **Egress.** The sandbox's network policy allows the Anthropic API host and
  `registry.npmjs.org`. Add hosts your tools need in `Sandbox.create()`.

Deliveries are deduplicated on the event ID in the function instance's memory,
with "handled" and "in flight" tracked separately. That is best effort: Vercel
may serve a retry from another instance. Nothing depends on it, because
claiming a work item is atomic on the server.

Anyone who can create a session in your workspace with this `environment_id`
gets a Sandbox on your Vercel bill. The environment is the unit of trust.
