# The shared agent and environment for the webhook-started providers

`cloudflare-containers/`, `cloudflare-worker/`, `daytona/`, `modal/`, and
`vercel/` all run the same demo agent against the same self-hosted
environment. Both are declared here, once:

- [`agents/webhook-demo.md`](agents/webhook-demo.md) is the agent. The
  frontmatter is its configuration and the prose is its system prompt.
- [`environments/webhook-demo.yaml`](environments/webhook-demo.yaml) is the
  self-hosted environment, a work queue that the provider you deploy drains.

Create them from this directory. It needs the
[`ant` CLI](https://platform.claude.com/docs/en/cli-sdks-libraries/cli/quickstart)
2.0 or later and `jq`:

```sh
ant apply .          # shows the plan, creates both once you approve, records their IDs in claude-lock.json
jq -r '.resources["./environments/webhook-demo.yaml"].id' claude-lock.json    # the env_... ID a provider needs
```

Then follow the README of the provider you are deploying. Each one tells you
where that `env_...` ID goes and how to start a test session.

To change the agent later, edit its file and run `ant apply .` again. It
publishes a new version of the same agent, because `claude-lock.json`
remembers which resources these files became. This repository ignores that
file, since every reader creates their own resources. In a project of your
own, commit it.

## Run it from here, not from the parent directory

`ant apply` walks the directory it is given. From
`self-hosted-sandboxes/` it would also create the agents and environments
that `docker/`, `docker-memory/`, `archil/`, and `openshell/` declare. It
would also leave `claude-lock.json` in that parent directory, and `ant apply`
finds a lockfile in any directory above the one it runs from. Every demo below
would then record its IDs there, where its own `start.sh` does not look.
