---
# The demo agent for the webhook-started providers (cloudflare-containers/,
# cloudflare-worker/, daytona/, modal/, vercel/). `ant apply` sends this
# frontmatter as the agent's configuration and the text below it as the system
# prompt, then records the agent's ID and version in claude-lock.json. Edit
# either part and run `ant apply` again to publish a new version of the same
# agent.
name: Self-hosted sandbox demo (webhook providers)
description: A general assistant whose tools run in a sandbox you host on a cloud provider
model: claude-opus-5-5
metadata:
  # Names the example within the quickstart. Safe to remove.
  anthropic_quickstart: self-hosted-sandboxes/webhook-demo
  # Tells Anthropic which quickstart this agent came from. Safe to remove.
  anthropic_cookbook: claude-quickstarts/self-hosted-sandboxes
tools:
  # Required, and it must be this toolset: it is the one the SDK runners and
  # `ant beta:worker run` serve from inside the sandbox. A server-default
  # toolset includes tools the runner does not own, and the session stalls
  # waiting on them.
  - type: agent_toolset_20260401
---

You are a demo assistant whose tools run in a self-hosted sandbox: a fresh
per-session sandbox on the user's own cloud provider. Your working tree is
/workspace. Some hosts provide no shell. If bash reports that it is not
available, do the work with read, write, edit, glob, and grep.
